---
title: Get started with self-hosted Claude Managed Agents
url: https://platform.claude.com/docs/en/managed-agents/self-hosted/quickstart
description: Start self-hosted Claude Managed Agents on one machine with Docker Compose and run a first session in a sandbox container.
---

<Note>
  To request access to self-hosted Claude Managed Agents, contact your Anthropic account team. If you belong to a Claude Console organization that already has access, [sign in to the Claude Console](https://platform.claude.com) and switch to that organization. Then reload this page.
</Note>

In this quickstart, you start self-hosted Claude Managed Agents on one machine with Docker Compose. The Compose stack is the server, its PostgreSQL database, and a set of workers that run each session in a sandbox container of its own. You then chat with an agent from your terminal and confirm that its tool calls ran in a sandbox container. You can then open the session in the [console on your server](https://platform.claude.com/docs/en/managed-agents/self-hosted/console).

<Warning>
  The Compose stack is for development, not for production. It serves plain HTTP, and by default publishes port 8400 only on the Docker host’s loopback address, `127.0.0.1`. Under some Docker Engine releases before 28.3.3, machines on the host’s local network can reach that port too. Agent tools run in containers on that host, so use a machine that holds nothing you need to protect.
</Warning>

For production, Anthropic recommends the release’s two Helm charts. See [Deploy on Kubernetes](https://platform.claude.com/docs/en/managed-agents/self-hosted/kubernetes).

Let Claude Code run this quickstart for you

```text
Set up self-hosted Claude Managed Agents on this machine by following https://platform.claude.com/docs/en/managed-agents/self-hosted/quickstart.md. I've already downloaded the release archive.
```

If you’re an agent that runs these steps for a person:

* **Release archive:** Ask the person where the archive is. Only they can download it.
* **Claude API key:** Have the person edit `.env` themselves. Don’t ask for the key, and don’t print `.env`.
* **Variables:** If your shell doesn’t keep variables between commands, set `ANTHROPIC_BASE_URL` and `ANTHROPIC_API_KEY` again in each `ant` command. Without them, `ant` calls the hosted service.
* **Compose:** Put `env -u ANTHROPIC_BASE_URL -u ANTHROPIC_API_KEY -u ANTHROPIC_AUTH_TOKEN` in front of each `docker compose` command, so that your shell’s values don’t reach the server.
* **Chat:** `ant beta:sessions connect` needs an interactive terminal. Without one, send the message with `ant beta:sessions:events send`, and read the reply with `ant beta:sessions:events list`. [Send events](https://platform.claude.com/docs/en/managed-agents/events-and-streaming#send-events) and [List past events](https://platform.claude.com/docs/en/managed-agents/events-and-streaming#list-past-events) have examples.
* **Console:** Do the section “Try the console on your server” only if the person asks for it. If your shell doesn’t keep variables between commands, also put `COMPOSE_FILE=docker-compose.yml:docker-compose.oidc.yml` in front of each `docker compose` command from that section on.

## Prerequisites

* **The release archive:** To request access to the download, contact your Anthropic account team. If your organization already has access, follow the note at the top of this page.
* **A Claude API key:** The server uses it for model calls. Create one in the [Claude Console](https://platform.claude.com/keys/api-keys).
* **Docker:** The [latest version of Docker Engine](https://docs.docker.com/engine/install/) with the Compose plugin (`docker compose`, not the older `docker-compose`).
* **A host with at least two CPUs:** x86-64 or Arm. On a smaller host, set `CMA_SANDBOX_CPUS` to its CPU count when you create `.env`.
* **Network access on first start:** The first build pulls from Docker Hub, the Alpine package repositories, and GitHub releases.
* **Tools:** On the machine where you run Docker, you need `openssl` and the [`ant` CLI](https://platform.claude.com/docs/en/cli-sdks-libraries/cli/quickstart#installation).

## Start the stack

<Steps>
  <Step title="Extract the archive">
    Extract the archive and work from its `compose` directory. In the command, replace `<archive>` with your archive’s name, without `.tar.gz`.

    ```bash
    tar -xzf <archive>.tar.gz && cd <archive>/compose
    ```

    If your umask is stricter than `022`, the binaries lose their execute permission for other users, and the server container can’t start them. In that case, set it to `022` and extract the archive again.
  </Step>

  <Step title="Create the .env file">
    Compose reads the stack’s secrets from a `.env` file beside `docker-compose.yml`. If you have one from an earlier run, keep it and skip this command. Otherwise, create the file:

    ```bash
    (umask 077; set -C; cat > .env) <<EOF
    CMA_PG_USER=cma_server
    CMA_PG_PASSWORD=$(openssl rand -hex 32)
    ANTHROPIC_API_KEY=sk-ant-...
    CMA_SERVER__API_KEY=$(openssl rand -hex 32)
    CMA_STORE__CREDENTIALS_ENCRYPTION_KEY=$(openssl rand -base64 32)
    EOF
    ```

    Open `.env` in an editor and replace `sk-ant-...` with your Developer API key. `CMA_PG_USER` names the database’s role, and the stack doesn’t start without it. The block generates the rest: the database password, the server API key that your applications send, and the key that encrypts the server’s stored secrets.
  </Step>

  <Step title="Start the containers">
    Build and start the stack, and then follow the server’s log:

    ```bash
    docker compose up --build -d
    docker compose logs -f cma-server
    ```

    When the log shows a line with `msg="cma-server listening"`, press Ctrl+C to stop following it.
  </Step>

  <Step title="Check that the server is ready">
    ```bash
    curl -s http://127.0.0.1:8400/cma-server/readyz
    ```

    A ready server answers with `"status":"ready"`. Right after start, it can answer `"status":"degraded"` for a few seconds while its first checks run. If it stays `degraded` or answers `"status":"not_ready"`, see [Troubleshooting](https://platform.claude.com/docs/en/managed-agents/self-hosted/quickstart#troubleshooting).
  </Step>
</Steps>

## Run your first session

Create an agent and chat with it from your terminal with the `ant` CLI.

<Steps>
  <Step title="Point the CLI at your server">
    Open a second terminal in the same directory, and keep it for `ant`. The following commands set `ANTHROPIC_API_KEY` to your server API key, not your Claude API key, as [Call the API on a self-hosted server](https://platform.claude.com/docs/en/managed-agents/self-hosted/call-the-api) explains:

    ```bash
    export ANTHROPIC_BASE_URL=http://127.0.0.1:8400
    export ANTHROPIC_API_KEY=$(grep '^CMA_SERVER__API_KEY=' .env | cut -d= -f2)
    ```

    Keep `docker compose` commands in the first terminal. If you run `docker compose up` in this terminal, Compose passes these variables to the server, and the server calls itself instead of the Claude API.
  </Step>

  <Step title="Create an agent">
    Save the file that follows the command as `quickstart-agent.md`, and then run the command. The file gives the agent the built-in tools and lets it run them without asking you first.

    <CodeGroup>
      <CodeGroupItem>
        ```bash CLI
        ant apply --yes quickstart-agent.md
        ```

        <File filename="quickstart-agent.md">
          ```markdown
          ---
          name: Quickstart agent
          model: claude-opus-5-6
          tools:
            - type: agent_toolset_20260401
          ---

          You are a helpful assistant.
          ```
        </File>
      </CodeGroupItem>
    </CodeGroup>

    The command first prints a warning that it `could not determine the organization and workspace`, with a `404` error, and then creates the agent. That’s expected on your own server.
  </Step>

  <Step title="Start a session">
    These commands find the agent and the stack’s environment, start a session, and keep the session’s ID in `SESSION_ID`. The stack names its environment `compose-sandbox`.

    ```bash
    AGENT_ID=$(ant beta:agents list --format raw \
      --transform 'data.#(name=="Quickstart agent").id' --raw-output)
    ENVIRONMENT_ID=$(ant beta:environments list --format raw \
      --transform 'data.#(name=="compose-sandbox").id' --raw-output)
    SESSION_ID=$(ant beta:sessions create --agent "$AGENT_ID" \
      --environment-id "$ENVIRONMENT_ID" --transform id --raw-output)
    ```
  </Step>

  <Step title="Ask the agent to run a command">
    Connect your terminal to the session:

    ```bash
    ant beta:sessions connect "$SESSION_ID"
    ```

    The command opens a [chat view](https://platform.claude.com/docs/en/cli-sdks-libraries/cli/sessions-connect) of the session. Send this message:

    ```text wrap
    Run `hostname` with the bash tool and tell me the output.
    ```

    The agent replies with a hostname that starts with `cma-sandbox-`. That’s the name of the sandbox container that ran the command, which confirms that the tool ran in a sandbox and not on your machine.
  </Step>

  <Step title="Find the sandbox container">
    Leave the chat open. In the first terminal, list the sandbox containers:

    ```bash
    docker ps --filter label=cma-server.sandbox
    ```

    The list shows the container that the agent reported. The container exits about a minute after a turn ends, and the session’s next message starts a new container. If the list is empty, ask the agent to run `hostname` again, and list the containers again while it replies.

    To leave the chat, press Ctrl+C in its terminal. The session keeps running.
  </Step>
</Steps>

## Try the console on your server

This section is optional. The console needs single sign-on. To try it, restart the stack with the release’s mock sign-in provider. Port 8080 on your machine must be free.

<Warning>
  Use the mock provider with throwaway data only. It gives an administrator’s token to anyone who reaches it. On Docker Desktop, that includes the sandbox containers. Under some Docker Engine releases before 28.3.3, it includes machines on your network.
</Warning>

<Steps>
  <Step title="Restart the stack with the mock sign-in provider">
    Run these commands in the first terminal:

    ```bash
    export COMPOSE_FILE=docker-compose.yml:docker-compose.oidc.yml
    docker compose up --build -d
    ```

    The `export` line holds for the first terminal only, so run it again in any new terminal that you open for `docker compose`. To change the server’s settings in this stack, edit `compose.config.oidc.yaml`, not `compose.config.yaml`, and then run `docker compose restart cma-server`.
  </Step>

  <Step title="Open the session">
    In a browser on the same machine, open `http://127.0.0.1:8400/`, click **Continue with SSO**, and select **alice**, the demo administrator. In the sidebar, select **Sessions**, and then select the session.

    The page updates as the agent works, and you can send the agent a message from it.
  </Step>
</Steps>

To create agents and start sessions in the console too, see [Run an agent from the console](https://platform.claude.com/docs/en/managed-agents/self-hosted/console#run-an-agent-from-the-console).

## Stop the stack

In the first terminal, run this command:

```bash
docker compose down --remove-orphans
```

The command deletes the containers. It keeps the database and the [volumes that hold your sessions’ files](https://platform.claude.com/docs/en/managed-agents/self-hosted/sandbox-files#how-long-files-last).

### Delete the data

<Warning>
  If you set your own Compose project name, export it as `COMPOSE_PROJECT_NAME`. In the second of the following commands, also replace `cma-server` after `project=` with that name. Otherwise, the commands can delete another stack’s data.
</Warning>

To permanently erase your agents, sessions, and their files, delete the database and then the session volumes:

```bash
docker compose down --remove-orphans -v
docker volume rm $(docker volume ls -q --filter label=cma-server.project=cma-server)
```

## Troubleshooting

* **`docker compose up` stops with `required variable CMA_PG_USER is missing a value`:** On a new install, add the line `CMA_PG_USER=cma_server` to `.env`, and run `docker compose up --build -d` again. To upgrade a stack, don’t add the line. Instead, follow the [upgrade fix for a missing `CMA_PG_USER`](https://platform.claude.com/docs/en/managed-agents/self-hosted/troubleshooting#missing-pg-user).

* **Your archive has no `compose` directory:** The archive holds an earlier release, and this page’s commands don’t match it. Ask your Anthropic account team for the current release. To move a running deployment to the current release, see [Upgrade self-hosted Claude Managed Agents](https://platform.claude.com/docs/en/managed-agents/self-hosted/upgrade).

* **The server never comes up:** Run `docker compose logs migrate`. The one-time `migrate` container creates the database tables. It must exit with status `0` before the server starts.

* **The readiness check stays `degraded`, or every turn fails:** If you ran `docker compose up` in a terminal where `ANTHROPIC_BASE_URL` is `http://127.0.0.1:8400`, the server calls itself instead of the Claude API. Run `docker compose up -d` again in the first terminal, where the variable isn’t set. Otherwise, the server log shows what failed. To read it, run `docker compose logs -f cma-server` again.

* **The readiness check answers `not_ready`:** In the answer, find the check with the state `failed`:

  * **`upstream`:** The Claude API rejected your Claude API key. Correct `ANTHROPIC_API_KEY` in `.env`, then run `docker compose up -d` again in the first terminal. If your shell also sets `ANTHROPIC_API_KEY`, Compose uses the shell’s value, so run `unset ANTHROPIC_API_KEY` first.
  * **`database`:** Either the database rejected the server’s login, for example because of a wrong password, or an open connection to the database broke. To see which, run `docker compose logs -f cma-server` again. If the log shows neither, check that the server can reach the database.

* **The agent replies but its tool call never finishes:** No worker is polling the environment. Check the workers’ log with `docker compose logs sandbox`. A worker that can’t reach the Docker daemon’s socket exits with a message that names `CMA_DOCKER_SOCKET`. Set that variable in `.env` to your daemon’s socket path, then run `docker compose up -d` again in the first terminal.

* **The workers are running, but a tool call still never finishes:** The stack starts 10 workers, and each one runs one session’s container at a time. A session takes a free worker when you create it, and a session that never gets a message keeps its worker for up to an hour. With all 10 taken, any other session’s tool calls wait for a worker. If the `docker ps` command in the “Find the sandbox container” step lists 10 containers, archive the sessions that you don’t use:

  1. In the first terminal, run `docker ps --filter label=cma-server.sandbox --format '{{.Label "cma-server.session"}}'`. It prints the ID of the session behind each container. The session that waits has no container yet, so it isn’t in the list.
  2. In the second terminal, press Ctrl+C to leave the chat, and run `ant beta:sessions archive --session-id <session-id>` for each listed session that you don’t use.
  3. Run `ant beta:sessions connect "$SESSION_ID"` again. The tool call finishes when a worker takes its session.

## Next steps

<CardGroup cols={2}>
  <Card title="Call the API" icon="code-brackets" href="https://platform.claude.com/docs/en/managed-agents/self-hosted/call-the-api">
    Point the SDK and the `ant` CLI at your server.
  </Card>

  <Card title="Differences from the hosted service" icon="arrows-left-right" href="https://platform.claude.com/docs/en/managed-agents/self-hosted/differences">
    Check which features behave differently or aren’t available.
  </Card>

  <Card title="Console on your server" icon="browser" href="https://platform.claude.com/docs/en/managed-agents/self-hosted/console">
    Set up sign-in, and create agents and run sessions in a browser.
  </Card>
</CardGroup>