---
title: Accept workload authorization grants
url: https://platform.claude.com/docs/en/managed-agents/self-hosted/accept-workload-authorization-grants
description: Set up an OAuth authorization server and an MCP server for the grants that a self-hosted Claude Managed Agents deployment signs.
---

Set up your authorization server and MCP server for the [workload authorization grants](https://platform.claude.com/docs/en/managed-agents/self-hosted/workload-authorization-grants) that a [self-hosted Claude Managed Agents](https://platform.claude.com/docs/en/managed-agents/self-hosted) deployment trades for access tokens.

## Check that your authorization server fits

The grant is a JSON Web Token (JWT), sent under the JWT bearer grant type ([RFC 7523](https://www.rfc-editor.org/rfc/rfc7523)) with the `resource` and `scope` parameters. Its `typ` follows the [Workload Authorization Grant](https://datatracker.ietf.org/doc/draft-carleton-workload-authz-grant/) draft specification.

The deployment’s users create agents and choose the MCP server, scope, and tenant (`aud_tenant`), so make every check on each request:

* The signature is `RS256`, `ES256`, `ES384`, or `ES512` under the key set that you trust for `iss`.
* The grant’s `typ` header is `oauth-wag+jwt`, `aud` holds your issuer URL, `exp` hasn’t passed, and `jti` is new.
* The `iss` and `agent_id` claims together name an agent that the deployment’s operator listed for you. Don’t go by `sub`, which can change, or by a claim that agents share.
* The agent can use the MCP server in `resource`.
* The agent can have what the `scope` parameter requests, or your default if it’s absent.

If you can’t make a check, or you or the MCP server serves several tenants, don’t accept grants. For those cases, first have the operator ask their Anthropic account team.

The one exception is Keycloak, an open-source authorization server that lacks the `typ`, `agent_id`, and `resource` checks. [Set up Keycloak for workload authorization grants](https://platform.claude.com/docs/en/managed-agents/self-hosted/accept-workload-authorization-grants-keycloak) makes up for them and replaces steps 1 to 6 of the next section.

## Trust the deployment

As the authorization server’s administrator, follow these steps:

1. From the operator, get the deployment’s issuer URL and the key set at its `jwks_uri`.
2. Trust both for grants. Keep a fetched key set for 5 minutes at most. Replace a pasted one at once with each whole new set, in any registered client too.
3. Issue short-lived bearer tokens and no refresh tokens. Give each an audience that only the MCP server in `resource` accepts.
4. If you also issue the deployment’s single sign-on tokens, get the `audiences` of its `auth.issuers` entry, and keep them out of agents’ tokens. An MCP server could otherwise call the deployment’s API.
5. Serve [RFC 8414](https://www.rfc-editor.org/rfc/rfc8414) or OpenID Connect metadata with no redirect. It needs the exact `issuer`, the grant type in `grant_types_supported`, and an `https` `token_endpoint` with no query. A token endpoint on a private address must share your issuer URL’s host.
6. If you require a client, register one with `private_key_jwt` under the key set and an ID other than the deployment’s issuer URL. Its assertion’s `aud` is your issuer URL, and its `exp` is 150 seconds after its `iat`. Allow only this grant type, and accept each `jti` once.
7. Give the operator your exact issuer URL, token endpoint, scope names, and any client ID. Say whether a service on those ports or the MCP server’s, such as an admin API, trusts the deployment’s network.

## Set up the MCP server

As the MCP server’s owner, follow these steps:

1. Serve [RFC 9728](https://www.rfc-editor.org/rfc/rfc9728) metadata at the well-known address, and at any `resource_metadata` address in your `401`, with no redirect. Set `resource` to the URL that agents call, and add the authorization server’s exact issuer URL to `authorization_servers`.
2. Before you act on a request, verify or introspect its token. Check the issuer, expiry, scope, and audience.
3. Answer `401` to a missing or invalid token, and `403` to a missing scope. After a tool has started, report any failure as a tool error instead. Otherwise, the deployment can send the request again, and the tool runs twice.
4. Keep tokens out of tool results and descriptions.

## Check the result

The [operator’s tests](https://platform.claude.com/docs/en/managed-agents/self-hosted/workload-authorization-grants#check-the-result) try only your `agent_id` and `scope` checks, and expect `invalid_grant` and `invalid_scope`. Confirm the untested checks in your configuration. A self-signed grant or client assertion must fail on its signature. Send the MCP server a working token with two letters near its end swapped, then a valid token for another audience. Each must get `401`.