---
title: Call the API on a self-hosted server
url: https://platform.claude.com/docs/en/managed-agents/self-hosted/call-the-api
description: Point the official SDK, cURL, or the ant CLI at your self-hosted Claude Managed Agents server, start a session, and read the agent's reply. Then connect workers of your own, if you need them.
---

<Note>
  To request access to self-hosted Claude Managed Agents, contact your Anthropic account team. If you belong to a Claude Console organization that already has access, [sign in to the Claude Console](https://platform.claude.com) and switch to that organization. Then reload this page.
</Note>

A self-hosted Claude Managed Agents server has the same API as Anthropic’s hosted [Managed Agents](https://platform.claude.com/docs/en/managed-agents/overview) service. Your code calls it with the official SDK, cURL, or the `ant` CLI. Two things change: the base URL is your server’s address, and the API key is your [server API key](https://platform.claude.com/docs/en/managed-agents/self-hosted#the-three-credentials) instead of a Claude API key.

To create agents and run sessions in a browser, see [Use the console on your server](https://platform.claude.com/docs/en/managed-agents/self-hosted/console).

## Prerequisites

* **A running server:** Start one with [Get started with self-hosted Claude Managed Agents](https://platform.claude.com/docs/en/managed-agents/self-hosted/quickstart) or [Deploy on Kubernetes](https://platform.claude.com/docs/en/managed-agents/self-hosted/kubernetes).
* **Access to the server:** If someone else runs the server, ask them for its address and how to authenticate. If they use single sign-on, see [Let developers log in from a terminal](https://platform.claude.com/docs/en/managed-agents/self-hosted/configure#let-developers-log-in-from-a-terminal).
* **The `ant` CLI:** Install the latest version, as the [CLI quickstart](https://platform.claude.com/docs/en/cli-sdks-libraries/cli/quickstart#installation) shows.

## Point your client at your server

The SDK and the `ant` CLI read the server address from `ANTHROPIC_BASE_URL` and the API key from `ANTHROPIC_API_KEY`. Set both variables in a terminal that you keep for this server.

For the [quickstart stack](https://platform.claude.com/docs/en/managed-agents/self-hosted/quickstart), run these commands from the directory that holds your `.env` file:

```bash
export ANTHROPIC_BASE_URL=http://127.0.0.1:8400
export ANTHROPIC_API_KEY=$(grep '^CMA_SERVER__API_KEY=' .env | cut -d= -f2)
```

On Kubernetes, set the two variables as [Run a session](https://platform.claude.com/docs/en/managed-agents/self-hosted/kubernetes#run-a-session) shows, and keep its port-forward running.

In that terminal, every `ant` command, such as `ant beta:agents list`, reaches your server. Don’t run Claude Code or `docker compose` in that terminal, because they read the same variables.

## Start a session

A session needs the ID of an agent and the ID of an environment:

* **Agent:** Create one as [Create an agent](https://platform.claude.com/docs/en/managed-agents/agent-setup#create-an-agent) shows, with your client pointed at your server. If you send raw HTTP requests, replace `https://api.anthropic.com` in the URL with `$ANTHROPIC_BASE_URL`. If your server refuses the model, see [Use a newer model](https://platform.claude.com/docs/en/managed-agents/self-hosted/inference-provider#use-a-newer-model).
* **Environment:** The quickstart stack creates one named `compose-sandbox`, and the Helm charts create one named `default`. `ant beta:environments list` prints each environment’s name and ID. For your own workers, it’s the ID that the admin CLI printed in [Run your own workers](https://platform.claude.com/docs/en/managed-agents/self-hosted/call-the-api#point-a-worker-at-your-server).

Put your two IDs in your shell, in place of these example IDs:

```bash
export AGENT_ID=agent_011CYm1BLqPXpQRk5khsSXrs
export ENVIRONMENT_ID=env_01595EKxaaTTGwwY3kyXdtbs
```

The following example creates a session and sends its first message in the same request:

<CodeGroup>
  ```bash cURL
  curl -sS --fail-with-body "$ANTHROPIC_BASE_URL/v1/sessions" \
    -H "x-api-key: $ANTHROPIC_API_KEY" \
    -H "anthropic-version: 2026-10-21" \
    -H "anthropic-beta: managed-agents-2026-04-01" \
    -H "content-type: application/json" \
    -d '{
      "agent": "'"$AGENT_ID"'",
      "environment_id": "'"$ENVIRONMENT_ID"'",
      "initial_events": [
        {
          "type": "user.message",
          "content": [{"type": "text", "text": "List the files in the working directory."}]
        }
      ]
    }'
  ```

  ```bash CLI
  ant beta:sessions create --agent "$AGENT_ID" --environment-id "$ENVIRONMENT_ID" \
    --initial-event '{type: user.message, content: [{type: text, text: "List the files in the working directory."}]}'
  ```

  ```python Python
  import os

  from anthropic import Anthropic

  client = Anthropic()

  session = client.beta.sessions.create(
      agent=os.environ["AGENT_ID"],
      environment_id=os.environ["ENVIRONMENT_ID"],
      initial_events=[
          {
              "type": "user.message",
              "content": [
                  {"type": "text", "text": "List the files in the working directory."}
              ],
          },
      ],
  )
  print(session.id)
  ```

  ```typescript TypeScript
  import Anthropic from "@anthropic-ai/sdk";

  const client = new Anthropic();

  const session = await client.beta.sessions.create({
    agent: process.env["AGENT_ID"]!,
    environment_id: process.env["ENVIRONMENT_ID"]!,
    initial_events: [
      {
        type: "user.message",
        content: [{ type: "text", text: "List the files in the working directory." }]
      }
    ]
  });
  console.log(session.id);
  ```

  ```csharp C#
  using System;
  using Anthropic;
  using Anthropic.Models.Beta.Agents;
  using Anthropic.Models.Beta.Sessions;
  using Anthropic.Models.Beta.Sessions.Events;

  AnthropicClient client = new();

  var session = await client.Beta.Sessions.Create(new()
  {
      Agent = Environment.GetEnvironmentVariable("AGENT_ID")!,
      EnvironmentID = Environment.GetEnvironmentVariable("ENVIRONMENT_ID")!,
      InitialEvents =
      [
          new BetaManagedAgentsUserMessageEventParams
          {
              Content =
              [
                  new BetaManagedAgentsTextBlock
                  {
                      Text = "List the files in the working directory.",
                  },
              ],
          },
      ],
  });
  Console.WriteLine(session.ID);
  ```

  ```go Go
  package main

  import (
  	"context"
  	"fmt"
  	"os"

  	"github.com/anthropics/anthropic-sdk-go/v2"
  )

  func main() {
  	client := anthropic.NewClient()

  	session, err := client.Beta.Sessions.New(context.Background(), anthropic.BetaSessionNewParams{
  		Agent: anthropic.BetaSessionNewParamsAgentUnion{
  			OfString: anthropic.String(os.Getenv("AGENT_ID")),
  		},
  		EnvironmentID: os.Getenv("ENVIRONMENT_ID"),
  		InitialEvents: []anthropic.BetaSessionNewParamsInitialEventUnion{{
  			OfUserMessage: &anthropic.BetaManagedAgentsUserMessageEventParams{
  				Content: []anthropic.BetaManagedAgentsUserMessageEventParamsContentUnion{{
  					OfText: &anthropic.BetaManagedAgentsTextBlockParam{
  						Text: "List the files in the working directory.",
  					},
  				}},
  			},
  		}},
  	})
  	if err != nil {
  		panic(err)
  	}
  	fmt.Println(session.ID)
  }
  ```

  ```java Java
  import com.anthropic.client.AnthropicClient;
  import com.anthropic.client.okhttp.AnthropicOkHttpClient;
  import com.anthropic.models.beta.sessions.SessionCreateParams;
  import com.anthropic.models.beta.sessions.events.BetaManagedAgentsUserMessageEventParams;

  void main() {
      AnthropicClient client = AnthropicOkHttpClient.fromEnv();

      var session = client.beta().sessions().create(SessionCreateParams.builder()
          .agent(System.getenv("AGENT_ID"))
          .environmentId(System.getenv("ENVIRONMENT_ID"))
          .addInitialEvent(BetaManagedAgentsUserMessageEventParams.builder()
              .addTextContent("List the files in the working directory.")
              .build())
          .build());
      IO.println(session.id());
  }
  ```

  ```php PHP
  <?php

  use Anthropic\Client;

  $client = new Client();

  $session = $client->beta->sessions->create(
      agent: (string) getenv('AGENT_ID'),
      environmentID: (string) getenv('ENVIRONMENT_ID'),
      initialEvents: [
          [
              'type' => 'user.message',
              'content' => [['type' => 'text', 'text' => 'List the files in the working directory.']],
          ],
      ],
  );
  echo $session->id, "\n";
  ```

  ```ruby Ruby
  require "anthropic"

  client = Anthropic::Client.new

  session = client.beta.sessions.create(
    agent: ENV.fetch("AGENT_ID"),
    environment_id: ENV.fetch("ENVIRONMENT_ID"),
    initial_events: [
      {
        type: :"user.message",
        content: [{type: :text, text: "List the files in the working directory."}]
      }
    ]
  )
  puts session.id
  ```

  ```rust Rust
  use anthropic::{
      Client,
      types::beta::sessions::{BetaManagedAgentsSessionInitialEventParams, SessionCreateParams},
  };

  #[tokio::main]
  async fn main() -> anyhow::Result<()> {
      let client = Client::from_env()?;

      let task = "List the files in the working directory.";
      let event = BetaManagedAgentsSessionInitialEventParams::user_message(task);
      let params = SessionCreateParams::builder()
          .agent(std::env::var("AGENT_ID")?)
          .environment_id(std::env::var("ENVIRONMENT_ID")?)
          .add_initial_event(event)
          .build();
      let session = client.beta().sessions().create(params).await?;
      println!("{}", session.id);
      Ok(())
  }
  ```
</CodeGroup>

The response holds the session’s ID, which starts with `sesn_`. The agent starts work at once. Its built-in tools, such as `bash`, run on a worker that serves the environment.

To watch the session, open the [console on your server](https://platform.claude.com/docs/en/managed-agents/self-hosted/console) in a browser, select **Sessions**, and then select the session. A session that you started with the server API key, as on this page, appears only to administrators.

To follow the session in your terminal instead, pass its ID to [`ant beta:sessions connect`](https://platform.claude.com/docs/en/cli-sdks-libraries/cli/sessions-connect):

```bash
ant beta:sessions connect sesn_011CZkZAtmR3yMPDzynEDxu7
```

For what else a session can do, such as pinning an agent version, see [Start a session](https://platform.claude.com/docs/en/managed-agents/sessions).

## Send a message and read the reply

Put your session’s ID in your shell, in place of this example ID:

```bash
export SESSION_ID=sesn_011CZkZAtmR3yMPDzynEDxu7
```

Wait until the session is idle before you run the next example. The example stops reading when a turn ends. If an earlier turn is still running, its end can stop the example before the reply to your message arrives. The console and `ant beta:sessions connect` both show the session’s status.

The following example sends a message and prints the agent’s reply. It opens the session’s event stream first, because a stream delivers only the events that come after it opens:

<CodeGroup exclude="shell">
  <CodeGroupItem language="cURL">
    This workflow needs more logic than a single shell command. Use the [Anthropic SDK](https://platform.claude.com/docs/en/cli-sdks-libraries/overview) to run it.
  </CodeGroupItem>

  <CodeGroupItem language="CLI">
    This workflow needs more logic than a single shell command. To send messages and read the replies in your terminal, use [`ant beta:sessions connect`](https://platform.claude.com/docs/en/cli-sdks-libraries/cli/sessions-connect).
  </CodeGroupItem>

  ```python Python
  import os

  from anthropic import Anthropic

  client = Anthropic()
  session_id = os.environ["SESSION_ID"]

  with client.beta.sessions.events.stream(session_id) as stream:
      client.beta.sessions.events.send(
          session_id,
          events=[
              {
                  "type": "user.message",
                  "content": [
                      {"type": "text", "text": "Summarize what you did in one sentence."}
                  ],
              },
          ],
      )

      for event in stream:
          match event.type:
              case "agent.message":
                  for block in event.content:
                      if block.type == "text":
                          print(block.text, end="")
              case "session.error":
                  error_message = event.error.message if event.error else "unknown"
                  print(f"\n[Error: {error_message}]")
              case "session.status_idle":
                  if event.stop_reason.type != "requires_action":
                      break
              case "session.status_terminated":
                  break
  ```

  ```typescript TypeScript
  import Anthropic from "@anthropic-ai/sdk";

  const client = new Anthropic();
  const sessionId = process.env["SESSION_ID"]!;

  const stream = await client.beta.sessions.events.stream(sessionId);
  await client.beta.sessions.events.send(sessionId, {
    events: [
      {
        type: "user.message",
        content: [{ type: "text", text: "Summarize what you did in one sentence." }]
      }
    ]
  });

  events: for await (const event of stream) {
    switch (event.type) {
      case "agent.message":
        for (const block of event.content) {
          if (block.type === "text") {
            process.stdout.write(block.text);
          }
        }
        break;
      case "session.error":
        console.log(`\n[Error: ${event.error?.message ?? "unknown"}]`);
        break;
      case "session.status_idle":
        if (event.stop_reason.type !== "requires_action") {
          break events;
        }
        break;
      case "session.status_terminated":
        break events;
    }
  }
  ```

  ```csharp C#
  using System;
  using Anthropic;
  using Anthropic.Models.Beta.Sessions.Events;

  AnthropicClient client = new();
  var sessionId = Environment.GetEnvironmentVariable("SESSION_ID")!;

  using var stream = await client.Beta.Sessions.Events.WithRawResponse.StreamStreaming(sessionId);
  await client.Beta.Sessions.Events.Send(sessionId, new()
  {
      Events =
      [
          new BetaManagedAgentsUserMessageEventParams
          {
              Content = [new BetaManagedAgentsTextBlock { Text = "Summarize what you did in one sentence." }],
          },
      ],
  });

  await foreach (var streamEvent in stream.Enumerate())
  {
      if (streamEvent.Value is BetaManagedAgentsAgentMessageEvent message)
      {
          foreach (var block in message.Content)
          {
              if (block.Value is BetaManagedAgentsTextBlock textBlock)
              {
                  Console.Write(textBlock.Text);
              }
          }
      }
      else if (streamEvent.Value is BetaManagedAgentsSessionErrorEvent error)
      {
          Console.WriteLine($"\n[Error: {error.Error?.Message ?? "unknown"}]");
      }
      else if (streamEvent.Value is BetaManagedAgentsSessionStatusIdleEvent idle
          && idle.StopReason?.Value is not BetaManagedAgentsSessionRequiresAction)
      {
          break;
      }
      else if (streamEvent.Value is BetaManagedAgentsSessionStatusTerminatedEvent)
      {
          break;
      }
  }
  ```

  ```go Go
  package main

  import (
  	"cmp"
  	"context"
  	"fmt"
  	"os"

  	"github.com/anthropics/anthropic-sdk-go/v2"
  )

  func main() {
  	client := anthropic.NewClient()
  	ctx := context.Background()
  	sessionID := os.Getenv("SESSION_ID")

  	stream := client.Beta.Sessions.Events.StreamEvents(ctx, sessionID, anthropic.BetaSessionEventStreamParams{})
  	defer stream.Close()

  	if _, err := client.Beta.Sessions.Events.Send(ctx, sessionID, anthropic.BetaSessionEventSendParams{
  		Events: []anthropic.BetaManagedAgentsEventParamsUnion{{
  			OfUserMessage: &anthropic.BetaManagedAgentsUserMessageEventParams{
  				Content: []anthropic.BetaManagedAgentsUserMessageEventParamsContentUnion{{
  					OfText: &anthropic.BetaManagedAgentsTextBlockParam{
  						Text: "Summarize what you did in one sentence.",
  					},
  				}},
  			},
  		}},
  	}); err != nil {
  		panic(err)
  	}

  events:
  	for stream.Next() {
  		switch event := stream.Current().AsAny().(type) {
  		case anthropic.BetaManagedAgentsAgentMessageEvent:
  			for _, block := range event.Content {
  				if block.Type == "text" {
  					fmt.Print(block.Text)
  				}
  			}
  		case anthropic.BetaManagedAgentsSessionErrorEvent:
  			fmt.Printf("\n[Error: %s]\n", cmp.Or(event.Error.Message, "unknown"))
  		case anthropic.BetaManagedAgentsSessionStatusIdleEvent:
  			if _, paused := event.StopReason.AsAny().(anthropic.BetaManagedAgentsSessionRequiresAction); !paused {
  				break events
  			}
  		case anthropic.BetaManagedAgentsSessionStatusTerminatedEvent:
  			break events
  		}
  	}
  	if err := stream.Err(); err != nil {
  		panic(err)
  	}
  }
  ```

  ```java Java
  import com.anthropic.client.AnthropicClient;
  import com.anthropic.client.okhttp.AnthropicOkHttpClient;
  import com.anthropic.core.JsonObject;
  import com.anthropic.models.beta.sessions.events.BetaManagedAgentsUserMessageEventParams;
  import com.anthropic.models.beta.sessions.events.EventSendParams;

  void main() {
      AnthropicClient client = AnthropicOkHttpClient.fromEnv();
      var sessionId = System.getenv("SESSION_ID");

      try (var stream = client.beta().sessions().events().streamStreaming(sessionId)) {
          client.beta().sessions().events().send(
              sessionId,
              EventSendParams.builder()
                  .addEvent(BetaManagedAgentsUserMessageEventParams.builder()
                      .addTextContent("Summarize what you did in one sentence.")
                      .build())
                  .build()
          );

          events:
          for (var event : stream) {
              switch (event.type().value()) {
                  case AGENT_MESSAGE -> {
                      for (var block : event.asAgentMessage().content()) {
                          block.text().ifPresent(textBlock -> IO.print(textBlock.text()));
                      }
                  }
                  case SESSION_ERROR -> {
                      var errorMessage =
                          event.asSessionError().error()._json().orElse(null) instanceof JsonObject json
                              ? json.values().get("message").asStringOrThrow()
                              : "unknown";
                      IO.println("\n[Error: " + errorMessage + "]");
                  }
                  case SESSION_STATUS_IDLE -> {
                      if (!event.asSessionStatusIdle().stopReason().isRequiresAction()) {
                          break events;
                      }
                  }
                  case SESSION_STATUS_TERMINATED -> {
                      break events;
                  }
                  default -> {}
              }
          }
      }
  }
  ```

  ```php PHP
  <?php

  use Anthropic\Beta\Sessions\Events\ManagedAgentsAgentMessageEvent;
  use Anthropic\Beta\Sessions\Events\ManagedAgentsSessionErrorEvent;
  use Anthropic\Beta\Sessions\Events\ManagedAgentsSessionRequiresAction;
  use Anthropic\Beta\Sessions\Events\ManagedAgentsSessionStatusIdleEvent;
  use Anthropic\Beta\Sessions\Events\ManagedAgentsSessionStatusTerminatedEvent;
  use Anthropic\Beta\Sessions\Events\ManagedAgentsTextBlock;
  use Anthropic\Client;

  $client = new Client();
  $sessionId = (string) getenv('SESSION_ID');

  $stream = $client->beta->sessions->events->streamStream($sessionId);
  $client->beta->sessions->events->send(
      $sessionId,
      events: [
          [
              'type' => 'user.message',
              'content' => [['type' => 'text', 'text' => 'Summarize what you did in one sentence.']],
          ],
      ],
  );

  foreach ($stream as $event) {
      switch (true) {
          case $event instanceof ManagedAgentsAgentMessageEvent:
              foreach ($event->content as $block) {
                  if ($block instanceof ManagedAgentsTextBlock) {
                      echo $block->text;
                  }
              }
              break;
          case $event instanceof ManagedAgentsSessionErrorEvent:
              printf("\n[Error: %s]\n", $event->error->message);
              break;
          case $event instanceof ManagedAgentsSessionStatusIdleEvent:
              if (!($event->stopReason instanceof ManagedAgentsSessionRequiresAction)) {
                  break 2; // Break foreach loop
              }
              break;
          case $event instanceof ManagedAgentsSessionStatusTerminatedEvent:
              break 2; // Break foreach loop
      }
  }
  $stream->close();
  ```

  ```ruby Ruby
  require "anthropic"

  client = Anthropic::Client.new
  session_id = ENV.fetch("SESSION_ID")

  stream = client.beta.sessions.events.stream_events(session_id)

  client.beta.sessions.events.send_(
    session_id,
    events: [{
      type: "user.message",
      content: [{type: "text", text: "Summarize what you did in one sentence."}]
    }]
  )

  stream.each do |event|
    case event
    when Anthropic::Beta::Sessions::BetaManagedAgentsAgentMessageEvent
      event.content.each do |block|
        print block.text if block.is_a?(Anthropic::Beta::Sessions::BetaManagedAgentsTextBlock)
      end
    when Anthropic::Beta::Sessions::BetaManagedAgentsSessionErrorEvent
      puts "\n[Error: #{event.error&.message || "unknown"}]"
    when Anthropic::Beta::Sessions::BetaManagedAgentsSessionStatusIdleEvent
      break unless event.stop_reason.is_a?(Anthropic::Beta::Sessions::BetaManagedAgentsSessionRequiresAction)
    when Anthropic::Beta::Sessions::BetaManagedAgentsSessionStatusTerminatedEvent
      break
    else
      # ignore other event types
    end
  end
  ```

  ```rust Rust
  use anthropic::{
      Client,
      types::beta::sessions::events::{
          BetaManagedAgentsAgentMessageContentBlock as Block, BetaManagedAgentsEventParams,
          BetaManagedAgentsSessionStatusIdleEventStopReason as StopReason,
          BetaManagedAgentsStreamSessionEvents as Event, EventSendParams,
      },
  };

  #[tokio::main]
  async fn main() -> anyhow::Result<()> {
      let client = Client::from_env()?;
      let session_id = std::env::var("SESSION_ID")?;

      let events = client.beta().sessions().events();
      let mut stream = events.stream(&session_id).await?;

      let task = "Summarize what you did in one sentence.";
      let params = EventSendParams::builder()
          .session_id(&session_id)
          .add_event(BetaManagedAgentsEventParams::user_message(task))
          .build();
      events.send(params).await?;

      while let Some(event) = stream.try_next().await? {
          match event {
              Event::AgentMessage(event) => {
                  for block in event.content {
                      if let Block::Text(block) = block {
                          print!("{}", block.text);
                      }
                  }
              }
              Event::SessionError(event) => {
                  let message = event.error.message().unwrap_or("unknown");
                  println!("\n[Error: {message}]");
              }
              Event::SessionStatusIdle(idle)
                  if let StopReason::RequiresAction(_) = idle.stop_reason => {}
              Event::SessionStatusIdle(_) | Event::SessionStatusTerminated(_) => break,
              _ => {}
          }
      }
      Ok(())
  }
  ```
</CodeGroup>

Besides printing `agent.message` text, the loop handles three events:

* **`session.status_idle`:** The loop ends, unless the event’s `stop_reason.type` is `requires_action`.
* **`session.status_terminated`:** The loop ends.
* **`session.error`:** The loop prints the error’s message and keeps reading, because the server can retry a failed model call and finish the turn.

`requires_action` means that the session has paused for a tool call. What ends the pause depends on the call:

* **A custom tool call, or a request to confirm a tool call:** Only your code can answer it. If your agent uses either, see [Answer tool calls that pause the session](https://platform.claude.com/docs/en/managed-agents/events-and-streaming#answer-tool-calls-that-pause-the-session).
* **A call to a tool that a worker runs, such as `bash`:** This call normally doesn’t pause the session. If no worker takes the call for about 3 minutes, the session pauses until a worker returns the result. Your code has nothing to answer then. Keep the stream open, and the turn resumes when a worker runs the call.

Your server can close a stream after 10 minutes with no events, even while the agent works. The sample loop doesn’t reconnect.

For the other events that a session sends, and how to reconnect without missing any, see [Session event stream](https://platform.claude.com/docs/en/managed-agents/events-and-streaming).

## Move data in and out of a session

Data reaches a session and leaves it through the sandbox’s working directory or the Files API. [Sandbox files and time limit](https://platform.claude.com/docs/en/managed-agents/self-hosted/sandbox-files) explains how to move files and how long they last.

## Find more examples in the hosted guides

The hosted service’s guides explain the API’s [core concepts](https://platform.claude.com/docs/en/managed-agents/overview#core-concepts) and have examples for each feature. Their SDK and CLI examples call your server when you run them in the terminal where `ANTHROPIC_BASE_URL` and `ANTHROPIC_API_KEY` are set. Their cURL examples name `https://api.anthropic.com`, so replace that address with `$ANTHROPIC_BASE_URL` before you run one.

For some features, your server needs a setting first, or an example needs a change:

| Task | Hosted guide | On your server |
| ----- | ----- | ----- |
| Set an agent’s model, system prompt, and versions | [Define your agent](https://platform.claude.com/docs/en/managed-agents/agent-setup) | Some fields [depend on your inference provider](https://platform.claude.com/docs/en/managed-agents/self-hosted/inference-provider/feature-support). |
| Choose built-in tools or add custom tools | [Tools](https://platform.claude.com/docs/en/managed-agents/tools) | To let agents search or fetch, first [turn on web tools](https://platform.claude.com/docs/en/managed-agents/self-hosted/web-tools#turn-on-web-tools). Which ones exist depends on your inference provider. |
| Connect an MCP server and store its token | [MCP connector](https://platform.claude.com/docs/en/managed-agents/mcp-connector) and [Authenticate with vaults](https://platform.claude.com/docs/en/managed-agents/vaults) | Add the MCP server’s host to the [allowlist for MCP servers](https://platform.claude.com/docs/en/managed-agents/self-hosted/mcp-servers#allow-an-mcp-server). To [use OAuth credentials](https://platform.claude.com/docs/en/managed-agents/self-hosted/mcp-servers#oauth), add the token endpoint’s host too. |
| Give an agent skills | [Skills](https://platform.claude.com/docs/en/managed-agents/skills) | Keep each skill’s files in one top-level folder, as in `my-skill/SKILL.md`. The [prebuilt skills](https://platform.claude.com/docs/en/managed-agents/self-hosted/differences#features-that-arent-available) in that guide’s examples aren’t available, so upload custom skills instead. |
| Keep memory across sessions | [Using agent memory](https://platform.claude.com/docs/en/managed-agents/memory) | If you run your own workers, give them a writable `/mnt/memory` directory, as in [Memory stores in self-hosted sandboxes](https://platform.claude.com/docs/en/managed-agents/self-hosted-sandboxes-memory). |
| Hand work to other agents | [Multiagent orchestration](https://platform.claude.com/docs/en/managed-agents/multiagent-orchestration) | Your server’s settings can limit or turn off [dynamic workflows](https://platform.claude.com/docs/en/managed-agents/self-hosted/dynamic-workflows). |
| Work in a Git repository | [Accessing GitHub](https://platform.claude.com/docs/en/managed-agents/github) | [Allow the Git host](https://platform.claude.com/docs/en/managed-agents/self-hosted/git-repositories#allow-a-git-host) in your server’s settings. That guide’s example agent also needs `api.githubcopilot.com` on the allowlist for MCP servers. |
| Have a grader check the work against a rubric | [Define outcomes](https://platform.claude.com/docs/en/managed-agents/define-outcomes) | Outcomes aren’t available, and a `user.define_outcome` event gets a `400` error. Describe the task in a `user.message` event instead. |
| Follow a session and answer its tool calls | [Session event stream](https://platform.claude.com/docs/en/managed-agents/events-and-streaming) | That guide’s first example closes the stream at any pause, so start from the loop in [Send a message and read the reply](https://platform.claude.com/docs/en/managed-agents/self-hosted/call-the-api#send-a-message-and-read-the-reply) instead. |

[Differences from the hosted service](https://platform.claude.com/docs/en/managed-agents/self-hosted/differences) covers more features. Check it before you move an existing application.

## Run your own workers

The [quickstart stack](https://platform.claude.com/docs/en/managed-agents/self-hosted/quickstart) creates an environment and runs its workers. So do the Helm charts in [Deploy on Kubernetes](https://platform.claude.com/docs/en/managed-agents/self-hosted/kubernetes). If those workers are all that you need, skip this section.

You run workers as you do for [self-hosted sandboxes](https://platform.claude.com/docs/en/managed-agents/self-hosted-sandboxes): the same `ant beta:worker` commands and SDK workers, in the ways that [Deploy self-hosted workers](https://platform.claude.com/docs/en/managed-agents/self-hosted-sandboxes-workers) shows. The exception is workers triggered by webhooks, because your server sends none.

### Create an environment and its key

Create an environment and an environment key with the admin CLI, not in the Claude Console. The CLI, `cma-server-admin`, is at the top of the release archive, so run the command from there. For `-base-url`, pass the address where your workers reach the server:

* **Workers on the machine that runs the quickstart stack:** `http://127.0.0.1:8400`
* **Workers on another machine:** the `https` address of the [TLS proxy that you put in front of the server](https://platform.claude.com/docs/en/managed-agents/self-hosted/kubernetes#put-tls-in-front-of-the-server)

The admin CLI calls the server at the same address, so run it on a machine that can reach that address.

```bash
echo "$ANTHROPIC_API_KEY" | ./cma-server-admin bootstrap \
  -base-url http://127.0.0.1:8400 -name my-env -key-file -
```

The command prints the worker’s settings, the command that starts a worker, and the key’s ID and expiry:

```text wrap
export ANTHROPIC_BASE_URL='http://127.0.0.1:8400'
export ANTHROPIC_ENVIRONMENT_ID='env_...'
export ANTHROPIC_ENVIRONMENT_KEY='sk-ant-oat01-...'
# the agent gets an unrestricted shell that runs as you and can reach anything you can
# in a new shell, make an empty directory, cd into it, paste the three export lines, then run the next line without its #
# mkdir -p cma-workspace && histchars= HISTFILE=/dev/null ant beta:worker poll --workdir "$PWD/cma-workspace"
# key id: 'etok_...'  expires: '...'
```

The command shows the key only once, so store the key, its ID, and its expiry in your secret manager. The key stops working after 365 days. Before then, follow [Replace an environment key for your own workers](https://platform.claude.com/docs/en/managed-agents/self-hosted/kubernetes#replace-an-environment-key-for-your-own-workers).

Keep the server API key off the machines that run workers. Run workers in a container or VM that holds nothing you need to protect. For your other security duties, see [Your security responsibilities](https://platform.claude.com/docs/en/managed-agents/self-hosted#your-security-responsibilities).

### Run a local experiment

The agent’s commands can read everything that you can. On the machine that runs the quickstart stack, that includes the keys in `.env`, so prefer a disposable machine.

To keep the server API key out of the worker’s variables, open a new shell where `ANTHROPIC_API_KEY` isn’t set. Run the three `export` lines there. Then, start the worker with these commands, not the printed one. The first command creates the worker’s working directory, because the worker doesn’t create it:

```bash
mkdir -p "$HOME/cma-workspace" "$HOME/.config/cma"
cat > "$HOME/.config/cma/worker.inputrc" <<'EOF'
$include /etc/inputrc
set disable-completion on
EOF
histchars= HISTFILE=/dev/null INPUTRC="$HOME/.config/cma/worker.inputrc" \
  ant beta:worker poll --workdir "$HOME/cma-workspace"
```

`histchars`, `INPUTRC`, and `HISTFILE` set up the shell behind the worker’s `bash` tool, so that it runs each command as the agent wrote it:

* **`histchars=`:** The shell doesn’t treat `!` as a reference to its command history.
* **`INPUTRC`:** The file turns off completion, which would otherwise consume each tab character in a command. Keep the file out of the working directory, where the agent’s file tools could rewrite it.
* **`HISTFILE=/dev/null`:** The shell neither reads nor writes a history file.

Use this worker for nothing else. It holds the environment key and runs every session’s tools in one process. It doesn’t clone a session’s repositories either. The session runs without them, and your client gets no error.

### Run workers in production

For anything but a local experiment, start one container for each session and run `ant beta:worker run` in it. [Launch sandboxes with a spawn script](https://platform.claude.com/docs/en/managed-agents/self-hosted-sandboxes-per-session#launch-sandboxes-with-a-spawn-script) shows how. Give the container’s image what [Build your own sandbox image](https://platform.claude.com/docs/en/managed-agents/self-hosted/call-the-api#build-your-own-sandbox-image) lists, and change three things in that setup:

* **Environment key:** Don’t pass `ANTHROPIC_ENVIRONMENT_KEY` into a session’s container. The server accepts that key for every session in the environment, and the container needs access to one session only.
* **Work item’s secret:** Pass this secret in place of the key, because the server accepts it for that one session only. [Forward the work item’s secret](https://platform.claude.com/docs/en/managed-agents/self-hosted-sandboxes-per-session#forward-the-work-items-secret) shows where your code receives it. Where that section sets `ANTHROPIC_WORK_SECRET`, put the secret in a file that only the container’s user can read. For example, pipe the secret to the container’s standard input, and have the container write the file before it starts the worker. Then, set `ANTHROPIC_WORK_SECRET_FILE` to the file’s path.
* **Server address:** Set `ANTHROPIC_BASE_URL` to an address that the container can reach. `http://127.0.0.1:8400` isn’t one.

For an SDK worker, two more points apply:

* **Version:** Build the worker on the latest version of the SDK, as [SDKs, CLI, and libraries](https://platform.claude.com/docs/en/cli-sdks-libraries/overview) describes. That version’s worker waits for approval before it runs a tool call that needs it, and never runs a call that a policy denies. A worker built on an earlier version runs every tool call as soon as it arrives.
* **Samples:** The samples in [Run the SDK worker inside the sandbox](https://platform.claude.com/docs/en/managed-agents/self-hosted-sandboxes-per-session#run-the-sdk-worker-inside-the-sandbox) read the environment key, so they don’t work here as they are.

### Build your own sandbox image

An image of your own needs these packages and settings:

* **Packages:** Git 2.38 or later, `curl`, `jq`, and ripgrep, which the worker’s `grep` tool searches with.

* **An extra package on Kubernetes:** An `nc` that supports `-z`, `-w`, and IPv6. The sandbox’s [startup checks](https://platform.claude.com/docs/en/managed-agents/self-hosted/kubernetes#startup-checks) use it.

* **Shell settings:** `histchars`, `HISTFILE`, and `INPUTRC`, as in the local experiment, and `TERMINFO`. Put these lines in the Dockerfile, before any `USER` line:

  ```dockerfile
  ENV histchars=
  RUN printf '\nset disable-completion on\n' >> /etc/inputrc
  ENV INPUTRC=/etc/inputrc TERMINFO=/etc/terminfo HISTFILE=/dev/null
  RUN test -r /etc/terminfo/d/dumb
  ```

  `TERMINFO` must name the directory that holds `d/dumb`, the terminal description that the worker’s `bash` reads. On Alpine with `bash` installed, that’s `/etc/terminfo`, as shown. On another base, such as Debian or Ubuntu, it’s `/lib/terminfo` or `/usr/share/terminfo`, whichever holds `d/dumb`. Write that directory in the `TERMINFO` setting and in the `RUN test` line, which stops the build if the file is missing.

The image also needs two scripts from the archive, which run before the worker starts:

1. Copy `image-build/with-repositories.sh` to `/usr/local/bin/cma-with-repositories`. It clones one session’s repositories.
2. Copy `image-build/with-egress.sh` to `/usr/local/bin/cma-with-egress`. It points the session’s tools at the [egress gateway](https://platform.claude.com/docs/en/managed-agents/self-hosted/agent-identity#environment-variable-credentials), if your server runs one.
3. Make both files executable.
4. Put both in front of the worker’s command, as in `cma-with-egress cma-with-repositories ant beta:worker run ...`. Skip this step if your image runs the archive’s `kubernetes/sandbox/worker.sh`, because that script starts the worker this way.

A worker that starts without `cma-with-repositories` runs the session with no repository. Your client gets no error.

### Move workers from the hosted service

If you already run workers for Anthropic’s hosted service, the same workers can serve your server instead. Do three things:

* Give the process that polls for work the three `export` values that the admin CLI printed.
* Start that process with `histchars`, `HISTFILE`, and `INPUTRC` set, as in the local experiment.
* Make the changes that [Run workers in production](https://platform.claude.com/docs/en/managed-agents/self-hosted/call-the-api#run-workers-in-production) describes, and check each session’s image against [Build your own sandbox image](https://platform.claude.com/docs/en/managed-agents/self-hosted/call-the-api#build-your-own-sandbox-image).

## Next steps

* [Let developers log in from a terminal](https://platform.claude.com/docs/en/managed-agents/self-hosted/configure#let-developers-log-in-from-a-terminal): Set up single sign-on, so that developers use the `ant` CLI under their own identity, in a terminal without `ANTHROPIC_API_KEY`.
* [Agent identity and credentials](https://platform.claude.com/docs/en/managed-agents/self-hosted/agent-identity): Let outside systems trust your agents, and keep vault credentials in your secret manager.
* [Inference provider](https://platform.claude.com/docs/en/managed-agents/self-hosted/inference-provider): Send model calls to a cloud provider or your own model gateway.