---
title: Deploy on Kubernetes
url: https://platform.claude.com/docs/en/managed-agents/self-hosted/kubernetes
description: Install the self-hosted Claude Managed Agents server and its sandboxes on a Kubernetes cluster with the two Helm charts in the release archive, then run a first session in a sandbox pod.
---

<Note>
  To request access to self-hosted Claude Managed Agents, contact your Anthropic account team. If you belong to a Claude Console organization that already has access, [sign in to the Claude Console](https://platform.claude.com) and switch to that organization. Then reload this page.
</Note>

This page takes an empty Google Kubernetes Engine (GKE) cluster to a session that runs a tool in a sandbox pod. It uses the two Helm charts in the release archive, which run the whole stack on the cluster:

* **`cma-server`:** Applies the database schema and runs two servers behind a Service, in the namespace `cma-server`.
* **`cma-sandboxes`:** Runs a dispatcher and the sandbox pods in the namespace `cma`. The dispatcher polls the server for work and gives each session its own sandbox pod, where a worker runs the agent’s shell and file tools.

Your PostgreSQL database stays outside both. On another kind of cluster, the steps are the same, but the cluster prerequisites and a few chart values differ. See [Other clusters](https://platform.claude.com/docs/en/managed-agents/self-hosted/kubernetes#other-clusters).

## Prerequisites

* **A cluster:** Kubernetes 1.30 or later, with:

  * The Agent Sandbox controller (on GKE, the [Agent Sandbox add-on](https://platform.claude.com/docs/en/managed-agents/self-hosted/kubernetes#set-up-the-add-on-on-gke))
  * Nodes that run gVisor (on GKE, a [GKE Sandbox node pool](https://docs.cloud.google.com/kubernetes-engine/docs/how-to/sandbox-pods))
  * A network plugin that enforces NetworkPolicy (on GKE, Dataplane V2 or Calico)

* **A database:** PostgreSQL 16 or later that the cluster can reach.

* **A registry:** One that the cluster can pull from. You build the images yourself.

* **A Claude API key:** The server uses it for model calls. To use another provider, see [Inference provider](https://platform.claude.com/docs/en/managed-agents/self-hosted/inference-provider).

* **Permissions:** Cluster-admin rights or the equivalent. The install creates namespaces, Roles, and a ClusterRoleBinding.

* **Tools on your machine:** `helm`, `kubectl`, `docker buildx`, `openssl`, and the [`ant` CLI](https://platform.claude.com/docs/en/cli-sdks-libraries/cli/quickstart#installation).

* **The release archive:** To request access to the download, contact your Anthropic account team. If your organization already has access, follow the note at the top of this page. After you download the archive, extract it. Run every command on this page from its top directory.

## Install the stack

<Steps>
  <Step title="Build and push the images">
    Set these variables to your own values. `PLATFORM` is your nodes’ architecture. `TAG` is the release’s version, which is in the archive’s name after the `v`. Both charts expect images that have this version as their tag.

    ```bash
    REGISTRY=us-docker.pkg.dev/my-project/cma
    TAG=1.2.3
    PLATFORM=linux/amd64
    ```

    Then build and push the three images:

    ```bash
    docker buildx build --platform "$PLATFORM" -f kubernetes/server/Dockerfile -t "$REGISTRY/cma-server-image:$TAG" --push .
    docker buildx build --platform "$PLATFORM" -f kubernetes/dispatcher/Dockerfile -t "$REGISTRY/cma-dispatcher:$TAG" --push .
    docker buildx build --platform "$PLATFORM" -t "$REGISTRY/cma-sandbox:$TAG" --push kubernetes/sandbox
    ```
  </Step>

  <Step title="Create a secrets file and the database">
    Create a file with a generated database password and a placeholder for your Claude API key:

    ```bash
    cat > secrets.env <<EOF
    PG_PASSWORD=$(openssl rand -hex 32)
    UPSTREAM_KEY=sk-ant-...
    EOF
    chmod 600 secrets.env
    ```

    Open `secrets.env` in an editor and replace `sk-ant-...` with your Claude API key. Then connect to your database server as an administrator, for example, with `psql`. Run this SQL, with the value of `PG_PASSWORD` in place of `...`:

    ```sql
    CREATE ROLE cma_server LOGIN PASSWORD '...';
    GRANT cma_server TO CURRENT_USER;
    CREATE DATABASE cma_server OWNER cma_server;
    ```
  </Step>

  <Step title="Create the server’s namespace and Secrets">
    Create the server’s namespace and its Secrets:

    ```bash
    source secrets.env
    ENCRYPTION_KEY=$(openssl rand -base64 32)
    kubectl create namespace cma-server
    kubectl label namespace cma-server pod-security.kubernetes.io/enforce=restricted pod-security.kubernetes.io/enforce-version=latest
    kubectl -n cma-server create secret generic cma-server-db --from-env-file=/dev/stdin <<EOF
    PGPASSWORD=$PG_PASSWORD
    EOF
    kubectl -n cma-server create secret generic cma-server-keys --from-env-file=/dev/stdin <<EOF
    CMA_SERVER__API_KEY=$(openssl rand -hex 32)
    CMA_STORE__CREDENTIALS_ENCRYPTION_KEY=$ENCRYPTION_KEY
    EOF
    kubectl -n cma-server create secret generic cma-server-upstream --from-env-file=/dev/stdin <<EOF
    ANTHROPIC_API_KEY=$UPSTREAM_KEY
    EOF
    ```

    Print the encryption key with `echo "$ENCRYPTION_KEY"`, and keep a copy outside the cluster. The server uses this key to encrypt the credentials that it stores, and a restored database needs it. Then delete `secrets.env`. The `cma-server-db` Secret keeps the database password.
  </Step>

  <Step title="Create the sandboxes’ namespace and certificate">
    Create the sandboxes’ namespace, and a certificate that the dispatcher serves and the sandboxes trust:

    ```bash
    kubectl create namespace cma
    kubectl label namespace cma pod-security.kubernetes.io/enforce=restricted pod-security.kubernetes.io/enforce-version=latest
    (umask 077 && openssl req -x509 -newkey ec -pkeyopt ec_paramgen_curve:P-384 -pkeyopt ec_param_enc:named_curve -nodes -days 825 \
      -subj "/CN=cma-dispatcher.cma.svc" \
      -addext "subjectAltName=DNS:cma-dispatcher.cma.svc,DNS:cma-dispatcher.cma.svc.cluster.local" \
      -keyout tls.key -out tls.crt)
    kubectl -n cma create secret tls cma-dispatcher-tls --cert=tls.crt --key=tls.key --dry-run=client -o yaml | kubectl apply -f - &&
    kubectl -n cma create configmap cma-dispatcher-ca --from-file=ca.crt=tls.crt --dry-run=client -o yaml | kubectl apply -f - && rm -f tls.key
    ```
  </Step>

  <Step title="Install the server">
    Save this as `cma-server-values.yaml`, with your registry and your database’s address:

    ```yaml
    earlierNames: false   # a new install
    image:
      registry: us-docker.pkg.dev/my-project/cma   # REGISTRY in the build commands
    database:
      # If the database doesn't store passwords as SCRAM, leave out require_auth.
      url: host=10.20.0.5 port=5432 user=cma_server dbname=cma_server sslmode=require require_auth=scram-sha-256   # your database's address
    environments:
      - name: default
        namespace: cma
    ```

    Add this line at the top level of the file. Replace `1.2.3` with the version that you set as `TAG` in the first step:

    ```yaml
    release: 1.2.3
    ```

    Without `release`, the install works, but the chart refuses any later `helm upgrade`, even one that only changes a setting.

    Then, install the chart:

    ```bash
    helm install cma-server kubernetes/server/chart --namespace cma-server -f cma-server-values.yaml --wait
    kubectl -n cma-server logs job/cma-server-environment-default
    ```

    The install creates the environment `default` and stores its key in the Secret `cma-environment` in the namespace `cma`. The second command prints one line that starts `filled Secret cma/cma-environment`. If a first `helm install` fails, run `helm uninstall` for that release before you install again.
  </Step>

  <Step title="Find the cluster addresses to block">
    This install lets sandboxes reach the public internet. A cluster’s API endpoint usually has a public address, so sandboxes could reach it too. To block it, you list its address under `egress.clusterCIDRs` in the next step.

    To print the address, run `gcloud container clusters describe my-cluster --format 'value(endpoint)'` with your cluster’s name.

    The chart itself blocks the private ranges `10.0.0.0/8`, `172.16.0.0/12`, `192.168.0.0/16`, and `100.64.0.0/10`. If your cluster has a pod, service, or node range outside those four, list that range as well.
  </Step>

  <Step title="Install the sandboxes">
    <Warning>
      With `egress.mode: publicInternet`, code in a sandbox can send any data that it can read to the public internet. If your agents handle sensitive data or untrusted content, [choose a narrower mode](https://platform.claude.com/docs/en/managed-agents/self-hosted/kubernetes#what-sandboxes-can-reach) before you install.
    </Warning>

    Save this as `cma-values.yaml`, with your registry and the addresses from the previous step:

    ```yaml
    platform: gke
    image:
      registry: us-docker.pkg.dev/my-project/cma   # REGISTRY in the build commands
    egress:
      mode: publicInternet
      clusterCIDRs:
        - 203.0.113.10/32                          # the cluster's API endpoint
      cmaServer:
        pods:
          namespace: cma-server
          matchLabels:
            anthropic.com/role: server
        port: 8400
    ```

    Copy the `release` line from `cma-server-values.yaml` into this file, because this chart also refuses `helm upgrade` without it.

    `egress.cmaServer` opens the path to your servers.

    If your cluster uses one of these DNS setups, add a line to the file:

    * **Cloud DNS for GKE, which Autopilot clusters use:** `gke: {dns: cloudDns}`
    * **NodeLocal DNSCache:** `gke: {dns: nodeLocalCache, kubeDnsUpstreamIP: <address>}`. To print the address, run `kubectl -n kube-system get svc kube-dns-upstream -o jsonpath='{.spec.clusterIP}'`.

    By default, sandboxes can’t start while your registry is down. To use images already on the nodes, set `image.pullPolicy` to `IfNotPresent`. With that policy, never reuse a tag, or nodes keep running the old image.

    Then, install the chart:

    ```bash
    helm install cma kubernetes/chart --namespace cma -f cma-values.yaml --wait
    ```
  </Step>
</Steps>

## Run a session

These steps use a new install’s names. If your server values file has `earlierNames: true`, find the names to use instead in [Earlier object and command names](https://platform.claude.com/docs/en/managed-agents/self-hosted/upgrade/special-cases#object-names).

<Steps>
  <Step title="Forward the server’s port">
    In one terminal, forward the server’s port to your machine:

    ```bash
    kubectl -n cma-server port-forward --address 127.0.0.1 svc/cma-server 8400:8400
    ```

    With `--address 127.0.0.1`, the command fails if another program already holds the port. In that case, free the port and run the command again before you continue, because that program could read the keys that you send there. Use `127.0.0.1`, not `localhost`, to reach the server.
  </Step>

  <Step title="Point the CLI at your server">
    In a second terminal, point the `ant` CLI at the forwarded port and read the server API key from the `cma-server-keys` Secret:

    ```bash
    export ANTHROPIC_BASE_URL=http://127.0.0.1:8400
    export ANTHROPIC_API_KEY=$(kubectl -n cma-server get secret cma-server-keys -o jsonpath='{.data.CMA_SERVER__API_KEY}' | base64 -d)
    ```
  </Step>

  <Step title="Create an agent and ask it to run a command">
    Follow three steps of the quickstart’s [Run your first session](https://platform.claude.com/docs/en/managed-agents/self-hosted/quickstart#run-your-first-session): Create an agent, Start a session, and Ask the agent to run a command. In Start a session, replace `compose-sandbox` with `default`, the name of the environment that the charts create.
  </Step>

  <Step title="Find the sandbox pod">
    The agent replies with the hostname of the pod that ran the command. In a third terminal, `kubectl -n cma get pods` lists a pod of that name beside the dispatcher’s. By default, the pod goes away about 5 minutes after the agent’s turn ends. If it isn’t in the list, ask the agent to run `hostname` again.

    To leave the chat, press Ctrl+C.
  </Step>
</Steps>

## Put TLS in front of the server

The server speaks plain HTTP on port 8400, and requests from your applications carry the server API key. Before clients outside the cluster connect, put a load balancer or ingress that terminates TLS in front of the `cma-server` Service. It must:

* Pass request paths and headers through unchanged.
* Accept request bodies up to 32 MiB. If you use the Files API, set [higher limits for uploads](https://platform.claude.com/docs/en/managed-agents/self-hosted/files#considerations).
* Pass responses through unbuffered.
* Set a default read timeout of 2 minutes. For Git requests, set a read timeout of 10 minutes for paths matching `^/cma-[a-z]+/git/`.
* Send traffic only to servers that are ready. The `cma-server` Service already does this. A load balancer that reaches the pods directly must probe `/cma-server/readyz` on each pod and skip one that returns `503`.
* Never resend a `POST` that a server already accepted.
* Never cache a response.

To check it from outside the cluster, run `curl -s https://<host>/cma-server/healthz`. The response is `{"status":"ok"}`.

## What sandboxes can reach

In `cma-values.yaml`, `egress.mode` sets what sandboxes can reach:

| `egress.mode` | What sandboxes can reach |
| ----- | ----- |
| `closed`, the default | Your servers and the dispatcher, and no DNS server |
| `publicInternet` | Your servers, the dispatcher, a DNS server, and the public internet |
| `gateway` | Your servers, the dispatcher, and, through the egress gateway, the hosts that you list. See [Turn on the gateway on Kubernetes](https://platform.claude.com/docs/en/managed-agents/self-hosted/agent-identity#turn-on-the-gateway-on-kubernetes). |

A prompt injection can make an agent send data to any address that its sandbox can reach. Use the narrowest mode in which your agents’ commands work:

* **`closed`, if commands need no network:** Commands such as `pip install` and `curl` to a website fail in this mode. See [Block internet access](https://platform.claude.com/docs/en/managed-agents/self-hosted/kubernetes#closed-mode).
* **`gateway`, if commands need only certain hosts:** List only those hosts. Code in a sandbox can send data to any host on the list that accepts uploads, such as a Git host. Leave out `api.anthropic.com`. These sandboxes don’t need it, and code that brings a Developer API key of its own can send data out through it. If you haven’t installed the sandboxes yet, replace `upgrade` with `install` in the last `helm` command of the [gateway’s steps](https://platform.claude.com/docs/en/managed-agents/self-hosted/agent-identity#install-the-gateway).
* **`publicInternet`, if commands need the whole internet:** Use it only for agents that handle neither sensitive data nor untrusted content.

Choose a mode before you run real sessions. After a change to or from `closed` or `gateway`, existing sandboxes stop working, and replacing them deletes their `/workspace` files.

The mode limits only the sandbox’s own traffic. Your server makes the model calls and connects to MCP servers, so they work in every mode. An agent can still send data through them.

### Block internet access

On AKS, first meet the [requirements for `closed` mode](https://platform.claude.com/docs/en/managed-agents/self-hosted/kubernetes#other-clusters). On any cluster, a sandbox doesn’t start in this mode if it can reach a DNS server on its node, such as NodeLocal DNSCache. See [Startup checks](https://platform.claude.com/docs/en/managed-agents/self-hosted/kubernetes#startup-checks).

A `closed` sandbox has no DNS, so it needs your server’s IP address. Print the address after you install the server:

```bash
kubectl -n cma-server get svc cma-server -o jsonpath='{.spec.clusterIP}'
```

If your server values file has `earlierNames: true`, the Service is named `cma-onprem`. Use that name in this command and in the next block’s `name` value.

In `cma-values.yaml`, replace the whole `egress` block with this one and set your server’s address:

```yaml
egress:
  mode: closed
  closed:
    hosts:
      - name: cma-server.cma-server.svc
        address: 10.96.0.20   # your server's address
  cmaServer:
    pods:
      namespace: cma-server
      matchLabels:
        anthropic.com/role: server
    port: 8400
```

Then, apply the file:

* **On a first install:** Install the sandboxes as in the last step of [Install the stack](https://platform.claude.com/docs/en/managed-agents/self-hosted/kubernetes#install-the-stack).
* **On an existing install:** This permanently deletes every session’s `/workspace` files, even if the session has finished. Let running sessions finish and [copy the files that you need](https://platform.claude.com/docs/en/managed-agents/self-hosted/restore-a-backup#copy-files) first. Follow the step “Remove the sandboxes of earlier sessions” in [Install the egress gateway](https://platform.claude.com/docs/en/managed-agents/self-hosted/agent-identity#install-the-gateway). Then, run `helm upgrade cma kubernetes/chart --namespace cma -f cma-values.yaml --wait`.

Data can still leave a `closed` sandbox. For example, code that brings its own key or token for your server can store data there. Before agents do real work, [check that pings are blocked](https://platform.claude.com/docs/en/managed-agents/self-hosted/kubernetes#check-pings) and [keep sandboxes off cluster DNS](https://platform.claude.com/docs/en/managed-agents/self-hosted/kubernetes#cluster-dns). Then, review the mode’s other limits in the [documentation in your release’s archive](https://platform.claude.com/docs/en/managed-agents/self-hosted#where-to-start).

### Check that pings are blocked

Some network plugins, such as kube-router in k3s, let pings bypass network policies. Code in a sandbox can then send data to any address in a ping, whichever `egress.mode` you set.

To test your cluster and block pings, follow these steps:

1. List the sandbox pods and their addresses with `kubectl -n cma get pods -l anthropic.com/role=sandbox -o wide`.

2. Pick two running pods in which no session has run a command. If you don’t have two, start two sessions of an agent that has no tools and send each a message.

3. Ping the second pod from the first:

   ```bash
   kubectl -n cma exec <first-pod-name> -c worker -- ping -c 2 -W 2 <second-pod-address>
   ```

   If the command reports `100% packet loss`, pings are blocked, and you’re done. Any other error proves nothing, so fix it and repeat the test.

4. If the ping gets an answer, run these commands on each sandbox node and have the node run them at every boot.

   Replace `veth` with the prefix of the pods’ interfaces, which `ip link` shows. If they have a `master`, such as `cni0` on k3s, write that name in place of `veth+`:

   ```bash
   iptables -w -t mangle -I PREROUTING 1 -i veth+ -p icmp --icmp-type echo-request -j DROP
   ip6tables -w -t mangle -I PREROUTING 1 -i veth+ -p ipv6-icmp --icmpv6-type echo-request -j DROP
   ```

5. Repeat the ping and check that it reports `100% packet loss`.

### Keep sandboxes off cluster DNS

A network policy that gives all pods cluster DNS also lets sandboxes send data out in lookups. In `closed` and `gateway` modes, exclude pods labeled `anthropic.com/role: sandbox` from any such policy.

The [startup checks](https://platform.claude.com/docs/en/managed-agents/self-hosted/kubernetes#startup-checks) can miss that access. Run the DNS checks in the [documentation in your release’s archive](https://platform.claude.com/docs/en/managed-agents/self-hosted#where-to-start) when you install and whenever your policies change.

### Startup checks

A sandbox doesn’t start if it can connect to an address that should be blocked. In every mode, it tests the cluster’s API Service and cloud metadata services. In `closed` and `gateway` modes, it also tests these addresses:

| Destination | Addresses | TCP ports |
| ----- | ----- | ----- |
| Internet | `1.1.1.1`, `2606:4700:4700::1111` | 53, 80, 443 |
| Cluster DNS (`closed` only) | The servers in the pod’s `/etc/resolv.conf` | 53 |
| NodeLocal DNSCache | `169.254.20.10` | 53 |
| Google Cloud’s DNS | `169.254.169.254` | 53 |
| Amazon VPC’s DNS | `169.254.169.253`, `fd00:ec2::253` | 53 |
| LocalDNS on Azure Kubernetes Service (AKS) | `169.254.10.10`, `169.254.10.11` | 53 |
| Azure’s DNS | `168.63.129.16` | 53 |

When a check fails, the sandbox’s `worker` container logs `refusing to start: this pod can still reach`, followed by an address. Common causes include the following:

* **Policies aren’t enforced:** Your network plugin must enforce them for the address’s IP version, including IPv6.
* **Your own rule opens the address:** Exclude sandboxes from that network policy or host firewall rule.
* **The address is a node’s DNS server:** Turn off [LocalDNS on AKS](https://platform.claude.com/docs/en/managed-agents/self-hosted/kubernetes#aks-localdns) or [NodeLocal DNSCache](https://docs.cloud.google.com/kubernetes-engine/docs/how-to/nodelocal-dns-cache), which can also answer at the cluster DNS address. Update any `gke.dns` value in `cma-values.yaml` to match.

#### Run the checks yourself

Before you upgrade in `closed` or `gateway` mode, test the table’s addresses for your mode. Pick a sandbox pod as in steps 1 and 2 of the [ping check](https://platform.claude.com/docs/en/managed-agents/self-hosted/kubernetes#check-pings). While the pod is running, use this command for each address and port:

```bash
kubectl -n cma exec <pod-name> -c worker -- nc -z -w 3 <address> <port> && echo reachable
```

If the command prints `reachable`, the startup check would fail. For a blocked address, `kubectl` reports only the exit code. An error about the pod or `nc` itself means that the test didn’t run.

## Set up the add-on on GKE

The Agent Sandbox add-on needs at least GKE 1.35.2-gke.1269000. Before 1.36.3-gke.1767000, an install uses the add-on’s `v1alpha1` API, and an automatic GKE upgrade can break your sandboxes.

If you’re installing release 0.16.0, stay on GKE 1.35 and [hold automatic upgrades](https://platform.claude.com/docs/en/managed-agents/self-hosted/kubernetes#hold-upgrades), because GKE can’t move a cluster back to an earlier minor version.

To set up the add-on for a new install of the latest release, follow these steps:

1. If you can, upgrade the cluster to 1.36.3-gke.1767000 or later.
2. Turn on the add-on with `gcloud beta container clusters update <cluster> --enable-agent-sandbox`. If it was already on, [check whether you need to migrate](https://platform.claude.com/docs/en/managed-agents/self-hosted/kubernetes#choose-your-path), even if you have no sandboxes.
3. If the cluster is still on an earlier version, [hold automatic upgrades](https://platform.claude.com/docs/en/managed-agents/self-hosted/kubernetes#hold-upgrades). After you install, [migrate your sandboxes](https://platform.claude.com/docs/en/managed-agents/self-hosted/kubernetes#upgrade-gke) before the hold ends.

On GKE 1.36.3-gke.1767000 or later, avoid Helm 4.0.0 through 4.1.0. With those versions, the sandbox chart installs but can refuse a later `helm upgrade`.

## Other clusters

Set `platform` in `cma-values.yaml` to `eks` for Amazon EKS, to `aks` for Azure Kubernetes Service (AKS), or to `generic` for any other cluster. All three need the upstream Agent Sandbox controller with its extensions, and a network plugin that enforces NetworkPolicy. They also need:

* **Amazon EKS:** A node group with gVisor’s `runsc` registered as a containerd handler named `runsc`. Label the nodes `cma.anthropic.com/sandbox-node=true`, and taint them `cma.anthropic.com/sandbox-node=true:NoSchedule`. The chart registers the `gvisor` RuntimeClass against that handler.
* **AKS:** A node pool with Pod Sandboxing, with the same label and taint as on Amazon EKS. Put the name of the cluster’s network policy engine (`cilium`, `calico`, or `azure`) in `aks.networkPolicy`. Test the chart on your cluster before agents do real work on it.
* **Any other cluster:** A RuntimeClass for gVisor or another sandboxed runtime. Put its name in `runtimeClass.name`.

On AKS, the `closed` and `gateway` modes need the `cilium` engine, [LocalDNS turned off](https://platform.claude.com/docs/en/managed-agents/self-hosted/kubernetes#aks-localdns), and extra setup from the [documentation in your release’s archive](https://platform.claude.com/docs/en/managed-agents/self-hosted#where-to-start). With another engine, keep `egress.mode: publicInternet`.

If the nodes of one of these clusters can’t run gVisor or Kata, you can [run sandboxes under `runc`](https://platform.claude.com/docs/en/managed-agents/self-hosted/kubernetes/runc). Sandboxes then share their node’s kernel, which isolates them less.

The folder `kubernetes/chart/examples/` in the archive has a complete values file for each kind of cluster. The Amazon EKS example [deletes a session’s files after 7 idle days](https://platform.claude.com/docs/en/managed-agents/self-hosted/kubernetes#free-a-sessions-volume).

### Turn off LocalDNS on AKS

LocalDNS is a DNS proxy on each node, and AKS might turn it on automatically. In the `closed` and `gateway` [egress modes](https://platform.claude.com/docs/en/managed-agents/self-hosted/kubernetes#what-sandboxes-can-reach), a sandbox that can reach it doesn’t start. For those modes, turn it off in every pool that can run sandboxes or the egress gateway.

Save Microsoft’s [LocalDNS configuration template](https://learn.microsoft.com/azure/aks/localdns-custom) as `localdns.json` and set its top-level `mode` to `Disabled`. For a new pool, pass `--localdns-config ./localdns.json` to `az aks nodepool add`.

Updating an existing pool reimages its nodes, which stops running commands but keeps `/workspace` files. If the test in the [documentation in your release’s archive](https://platform.claude.com/docs/en/managed-agents/self-hosted#where-to-start) shows that LocalDNS is on, update the pool:

```bash
az aks nodepool update --resource-group my-group --cluster-name my-cluster --name mypool \
  --localdns-config ./localdns.json
```

## Free a session’s volume

By the chart’s defaults, each session has a 10 GiB volume for `/workspace`. The volume stays after the session’s pod goes away, so the session’s next message finds its files. If an error ends a session, the dispatcher usually deletes that session’s volume within about 5 minutes.

With `dispatcher.retentionDays` set, the dispatcher can delete a volume once its session’s sandbox has been stopped for that many days. The session’s next sandbox then starts without the session’s files in `/workspace`, apart from new clones of its repositories. Choose more days than a session’s longest wait for a message plus your longest outage. The dispatcher can keep a volume longer, so archive a session whose files must go.

| To free | Do this |
| ----- | ----- |
| One session’s volume | Archive the session after its turn ends. The dispatcher usually deletes the volume within about 5 minutes. |
| The volumes of sessions that nobody archives | Set `dispatcher.retentionDays` in `cma-values.yaml`. Days that a sandbox was stopped before you set the value also count, so deletion can start within about 5 minutes after you apply it. The chart’s default, `0`, turns this off. |

Deleting a session also frees its volume, usually within 20 minutes. The dispatcher frees no volumes while it can’t reach your server or while the server refuses its environment key.

If your storage class’s reclaim policy is `Retain`, a volume’s disk and its files outlast any deletion, even an uninstall.

Some earlier releases keep the [volumes of deleted sessions](https://platform.claude.com/docs/en/managed-agents/self-hosted/upgrade/special-cases#deleted-sessions-volumes). Upgrading from one of them permanently deletes those volumes, so first copy out any files that you need.

The commands in this section are for GKE. On another cluster, use `sandboxclaims` in place of `sandboxes`.

If you deleted a session without archiving it and its volume stays, free the volume yourself:

1. Find the session’s ID in the dispatcher’s log. This command can print a line for each session that appears to be deleted and still has a volume, with the ID after `session_id`:

   ```bash
   kubectl -n cma logs deployment/cma-dispatcher --since=6m \
     | grep "could not check the claim's session" | grep "403 Forbidden"
   ```

   The dispatcher writes these lines every 5 minutes. If the session isn’t listed, wait 5 minutes and run the command again. If it still isn’t listed, run `kubectl -n cma get sandboxes -l anthropic.com/session-id=<session-id>`. If that lists nothing, the volume is gone. If it lists a sandbox, go on to step 2 with that ID.

2. Confirm that the session is deleted. With the port forwarded and `ANTHROPIC_API_KEY` set as in [Run a session](https://platform.claude.com/docs/en/managed-agents/self-hosted/kubernetes#run-a-session), run `ant --base-url http://127.0.0.1:8400 beta:sessions retrieve --session-id <session-id>`. Go on only if the answer is `404 Not Found` with `Session not found`. If the command prints a session, stop: that session isn’t deleted.

3. Delete the Kubernetes object that owns the volume. Unless the reclaim policy is `Retain`, the session’s files go with it:

   ```bash
   kubectl -n cma delete sandboxes -l anthropic.com/session-id=<session-id>
   ```

## Renew keys and certificates

An environment key is valid for 365 days, and the dispatcher’s certificate is valid for 825 days. Renew each before it expires.

In an environment key’s last 30 days, the server logs a warning on each request that uses the key. The warning starts `environment key is within 30 days of expiry`.

### Renew the environment key that the charts created

To see when the key expires, run `kubectl -n cma describe secret cma-environment`.

Run these two commands at least once in the key’s last 60 days, from the top directory of the installed release’s archive:

```bash
helm upgrade cma-server kubernetes/server/chart --namespace cma-server -f cma-server-values.yaml --wait
kubectl -n cma rollout restart deployment/cma-dispatcher
```

Each time the server chart’s `helm upgrade` command runs, it stores a new key in the Secret if the key expires within 60 days. Nothing else renews the key. The second command restarts the dispatcher so that it reads the new key.

### Renew the dispatcher’s certificate

Go back to the step “Create the sandboxes’ namespace and certificate.” Repeat its `openssl` command and the two `kubectl` commands after it. Then restart the dispatcher with `kubectl -n cma rollout restart deployment/cma-dispatcher`.

### Replace an environment key for your own workers

The charts renew only their own key. If you created a key yourself, as in [Create an environment and its key](https://platform.claude.com/docs/en/managed-agents/self-hosted/call-the-api#create-an-environment-and-its-key), replace it with the admin CLI. The CLI is at the top of the release archive.

Run the commands in the second terminal from [Run a session](https://platform.claude.com/docs/en/managed-agents/self-hosted/kubernetes#run-a-session), where `ANTHROPIC_API_KEY` holds the server API key. Keep the port-forward running in the first terminal. If you reach your server at another address, pass that address as `-base-url`, and you need no port-forward.

<Steps>
  <Step title="Create a new key for the same environment">
    For `-env`, pass the environment’s ID:

    ```bash
    echo "$ANTHROPIC_API_KEY" | ./cma-server-admin mint-key \
      -base-url http://127.0.0.1:8400 -env env_01595EKxaaTTGwwY3kyXdtbs -key-file -
    ```

    The command prints the new key, and it prints the key’s ID and expiry on standard error.
  </Step>

  <Step title="Move your workers to the new key">
    Set the new key as `ANTHROPIC_ENVIRONMENT_KEY` for each process that polls, and restart it.
  </Step>

  <Step title="Revoke the old key">
    A worker that still uses a revoked key gets a `401` error and gives up the session it was serving. To find the old key’s ID, run `list-keys` with the same `-base-url`, `-env`, and `-key-file` flags. When no worker uses the old key anymore, revoke it by that ID:

    ```bash
    echo "$ANTHROPIC_API_KEY" | ./cma-server-admin revoke-key \
      -base-url http://127.0.0.1:8400 -env env_01595EKxaaTTGwwY3kyXdtbs \
      -key-id etok_01AbCdEfGhIjKlMnOpQrStUv -key-file -
    ```
  </Step>
</Steps>

## Migrate sandboxes for a GKE upgrade

GKE’s automatic upgrades replace the Agent Sandbox add-on’s `v1alpha1` API with `v1beta1`, so your sandboxes need to move too.

### Who needs to migrate

Migrate if your cluster or any install of the sandbox chart still uses `v1alpha1`. To check the cluster, print its stored versions:

```bash
kubectl get crd sandboxes.agents.x-k8s.io -o jsonpath='{.status.storedVersions}'
```

Repeat for `sandboxclaims`, `sandboxtemplates`, and `sandboxwarmpools`, each followed by `.extensions.agents.x-k8s.io`.

To check each environment’s install, run `helm get manifest cma --namespace cma` with its own Helm release and namespace. Then, read the API version of the `SandboxTemplate` object.

If either check shows `v1alpha1`, your path depends on your GKE version:

| GKE version | APIs | What to do |
| ----- | ----- | ----- |
| Before 1.36.3-gke.1767000 | GKE serves `v1alpha1`. | [Hold upgrades](https://platform.claude.com/docs/en/managed-agents/self-hosted/kubernetes#hold-upgrades) and then [move to `v1beta1`](https://platform.claude.com/docs/en/managed-agents/self-hosted/kubernetes#move-to-v1beta1). |
| 1.36.3-gke.1767000 or later, but before 1.37.2-gke.1325000 | GKE serves both, and [unmoved sandboxes can break](https://docs.cloud.google.com/kubernetes-engine/docs/troubleshooting/known-issues#agentsandbox-v1alpha1-workload-failures). | Hold upgrades and move immediately. |
| 1.37.2-gke.1325000 or later | GKE removes `v1alpha1`. Without the move, no sandbox starts. | [Recover the cluster](https://platform.claude.com/docs/en/managed-agents/self-hosted/kubernetes#recover). Don’t start with the move. |

If an earlier move stopped partway and neither check shows `v1alpha1`, run [step 6 of the move](https://platform.claude.com/docs/en/managed-agents/self-hosted/kubernetes#move-to-v1beta1), which is safe to repeat.

### Hold automatic upgrades

[Configure a maintenance exclusion](https://docs.cloud.google.com/kubernetes-engine/docs/how-to/maintenance-windows-and-exclusions#configuring_a_maintenance_exclusion) for your version and finish the move before it ends:

| GKE version | Exclusion |
| ----- | ----- |
| 1.35 or a 1.36 patch from 1.36.3-gke.1767000 | `no_minor_upgrades` |
| An earlier 1.36 patch or 1.37 | `no_upgrades`, whose length GKE limits |

### Move to `v1beta1`

You need the following:

* A server that already runs the [latest release](https://platform.claude.com/docs/en/managed-agents/self-hosted/upgrade)
* That release’s archive, with its images pushed
* Either Helm 3 or Helm 4.1.1 or later
* Cluster administrator rights
* Any automated sync, such as Argo CD’s, turned off until its source matches your changes

If you’re also upgrading self-hosted Claude Managed Agents, the order depends on your GKE version:

* **Before 1.36.3-gke.1767000:** Finish that upgrade first and move once you’re sure that you’ll keep the new release.
* **1.36.3-gke.1767000 or later:** Upgrade the server chart and then follow [your GKE version’s path](https://platform.claude.com/docs/en/managed-agents/self-hosted/kubernetes#choose-your-path) instead of the upgrade guide’s `helm upgrade` for the sandbox chart.

Sandboxes can stop working from the cluster upgrade until the move ends. Rehearse on a staging cluster, and then move while few sessions are running.

<Steps>
  <Step title="Get GKE to serve both APIs">
    <Warning>
      GKE can’t return to 1.35, which you need to roll back to release 0.16.0 or earlier.
    </Warning>

    If your cluster is earlier than 1.36.3-gke.1767000, upgrade it to that version or a later 1.36 version. Continue as soon as this command returns no error:

    ```bash
    kubectl -n cma get sandboxes.v1beta1.agents.x-k8s.io,sandboxclaims.v1beta1.extensions.agents.x-k8s.io,sandboxtemplates.v1beta1.extensions.agents.x-k8s.io,sandboxwarmpools.v1beta1.extensions.agents.x-k8s.io
    ```

    If you get a `conversion webhook` error in the first few minutes, retry.
  </Step>

  <Step title="Edit each sandbox values file">
    In each environment’s sandbox values file (`cma-values.yaml`), remove `gke.sandboxAPIVersion` if you set it. Check that any `image.tag` or `image.references` matches your server’s release.
  </Step>

  <Step title="Switch each environment">
    From the top directory of your server’s release archive, delete the warm pools, upgrade the chart, and restart the dispatcher and any egress gateway. Use each environment’s own namespace, Helm release, values files, and `--set` options:

    ```bash
    kubectl -n cma delete sandboxwarmpools --all
    helm upgrade cma kubernetes/chart --namespace cma -f cma-values.yaml --wait
    kubectl -n cma rollout restart deployment
    ```

    Continue only after the upgrade succeeds. If it fails with only a [conflict on `.spec.replicas`](https://platform.claude.com/docs/en/managed-agents/self-hosted/troubleshooting#replicas-conflict), repeat this step with `--force-conflicts` added to `helm upgrade`.
  </Step>

  <Step title="Store every object as v1beta1">
    If other applications use Agent Sandbox, [migrate their objects](https://agent-sandbox.sigs.k8s.io/docs/getting_started/api-migration-guide/) first. Then, run this loop, which covers the whole cluster:

    ```bash
    for type in sandboxes.agents.x-k8s.io sandboxclaims.extensions.agents.x-k8s.io \
      sandboxtemplates.extensions.agents.x-k8s.io \
      sandboxwarmpools.extensions.agents.x-k8s.io; do
      kubectl get "$type" -A \
        -o jsonpath='{range .items[*]}{.metadata.namespace} {.metadata.name}{"\n"}{end}' |
        while read -r namespace name; do
          kubectl -n "$namespace" patch "$type" "$name" --type=merge -p '{}'
        done
    done
    ```

    Fix the cause of any refused patch, and repeat the loop until every line ends in `patched (no change)`.
  </Step>

  <Step title="Record v1beta1 as the only stored version">
    <Warning>
      Finish step 4 first, because Kubernetes doesn’t check that you did. After `v1alpha1` is gone, you can’t read or delete an object that you missed.
    </Warning>

    Run these commands once for the cluster, or later GKE versions refuse new sandboxes:

    ```bash
    kubectl patch crd sandboxes.agents.x-k8s.io --subresource=status \
      --type=merge -p '{"status":{"storedVersions":["v1beta1"]}}'
    kubectl patch crd sandboxclaims.extensions.agents.x-k8s.io --subresource=status \
      --type=merge -p '{"status":{"storedVersions":["v1beta1"]}}'
    kubectl patch crd sandboxtemplates.extensions.agents.x-k8s.io --subresource=status \
      --type=merge -p '{"status":{"storedVersions":["v1beta1"]}}'
    kubectl patch crd sandboxwarmpools.extensions.agents.x-k8s.io --subresource=status \
      --type=merge -p '{"status":{"storedVersions":["v1beta1"]}}'
    ```
  </Step>

  <Step title="Update owner references">
    Run this loop for each environment’s namespace, so that deleted sandboxes don’t leave volumes and Secrets behind:

    ```bash
    for object in $(kubectl -n cma get pvc,secrets,pods,services -o jsonpath='{range .items[?(@.metadata.ownerReferences[0].apiVersion=="agents.x-k8s.io/v1alpha1")]}{.kind}/{.metadata.name} {end}'); do
      kubectl -n cma patch "$object" --type=json -p '[{"op":"replace","path":"/metadata/ownerReferences/0/apiVersion","value":"agents.x-k8s.io/v1beta1"}]'
    done
    ```

    If an admission policy refuses the Secret edits, [leave Secrets out of the loop](https://platform.claude.com/docs/en/managed-agents/self-hosted/kubernetes#secrets-refused).
  </Step>
</Steps>

Then, [check the migration](https://platform.claude.com/docs/en/managed-agents/self-hosted/kubernetes#check-the-result).

#### If an admission policy refuses Secret edits

Omit `secrets,` from the loop in step 6. Then, whenever a sandbox from before the move is deleted, delete the Secrets whose names start with `<sandbox-name>-nonce`. Otherwise, its session can’t get a new sandbox.

### Recover a cluster that upgraded first

If your cluster reached 1.37.2-gke.1325000 before you finished the move, list its API versions:

```bash
kubectl api-versions | grep agents.x-k8s.io
```

The fix depends on which versions appear:

* **Both versions:** [Fix the stored versions](https://platform.claude.com/docs/en/managed-agents/self-hosted/kubernetes#failed-to-convert).
* **Only `v1beta1`:** [Reinstall the sandbox chart](https://platform.claude.com/docs/en/managed-agents/self-hosted/kubernetes#no-matches-for-kind) for each environment whose [install still uses `v1alpha1`](https://platform.claude.com/docs/en/managed-agents/self-hosted/kubernetes#choose-your-path). For the others, run [step 6 of the move](https://platform.claude.com/docs/en/managed-agents/self-hosted/kubernetes#move-to-v1beta1).

Then, [check the migration](https://platform.claude.com/docs/en/managed-agents/self-hosted/kubernetes#check-the-result).

#### Fix the stored versions

While a resource type still records `v1alpha1`, no sandbox starts or resumes, and the dispatcher logs `failed to convert object version`.

<Warning>
  This fix could make every object of a type unreadable. Ask Google Cloud support first, unless step 4 of the move patched every object on 1.36.3-gke.1767000 or a later 1.36 version.
</Warning>

To fix the record, follow these steps:

1. Run [step 5 of the move](https://platform.claude.com/docs/en/managed-agents/self-hosted/kubernetes#move-to-v1beta1).
2. [List the API versions](https://platform.claude.com/docs/en/managed-agents/self-hosted/kubernetes#recover) until only `v1beta1` appears.
3. Follow the fix for that result.

#### Reinstall the sandbox chart

If GKE removed `v1alpha1` before you switched an environment, `helm upgrade` fails with `no matches for kind "SandboxTemplate"`. Reinstall only after the cluster stops listing `v1alpha1`. Meet the [move’s requirements](https://platform.claude.com/docs/en/managed-agents/self-hosted/kubernetes#move-to-v1beta1) and, if you can, rehearse on a staging cluster.

Reinstalling erases Helm’s history but keeps sandboxes, volumes, and network policies. No session gets a sandbox until it’s done.

<Steps>
  <Step title="Edit the sandbox values file">
    Remove `gke.sandboxAPIVersion` if you set it. Check that any `image.tag` or `image.references` matches your server’s release. Change no other `egress` or `gke` value, because reinstalling doesn’t remove old policies.
  </Step>

  <Step title="Reinstall the chart">
    If you use Helm 4 and first installed from the archive’s Kustomize overlay, add `--server-side=false` to `helm install` in this step.

    These commands delete Helm’s history and the objects that Helm can’t update. Then, they reinstall the chart. Run them from the top directory of your server’s release archive. Use the environment’s own namespace, Helm release (also in `name=cma`), values files, and `--set` options:

    ```bash
    kubectl -n cma delete sandboxtemplates,sandboxwarmpools --all
    kubectl -n cma delete secret -l owner=helm,name=cma
    helm install cma kubernetes/chart --namespace cma -f cma-values.yaml --wait
    kubectl -n cma rollout restart deployment
    ```

    If the install fails, don’t run `helm uninstall`, which deletes the sandboxes’ network policies. Fix the cause and repeat this step, adding `--force-conflicts` to `helm install` if only `.spec.replicas` conflicts.
  </Step>

  <Step title="Update the owner references">
    Run [step 6 of the move](https://platform.claude.com/docs/en/managed-agents/self-hosted/kubernetes#move-to-v1beta1).
  </Step>

  <Step title="Delete leftover volumes">
    <Warning>
      Deleting a volume permanently deletes its files.
    </Warning>

    A sandbox that was deleted before step 3 leaves its volume behind. Compare `kubectl -n cma get pvc` with `kubectl -n cma get sandboxes`. Delete only the `workspace-<sandbox-name>` volumes whose sandbox isn’t listed.
  </Step>
</Steps>

### Check the migration

If you’re partway through upgrading self-hosted Managed Agents, first finish [Start the new release](https://platform.claude.com/docs/en/managed-agents/self-hosted/upgrade#start-the-new-release). Run its `helm upgrade` for any sandbox chart that you didn’t switch or reinstall.

Check that a [new session](https://platform.claude.com/docs/en/managed-agents/self-hosted/kubernetes#run-a-session) and an older one can each run a command. If not, read the dispatcher’s log with `kubectl -n cma logs deployment/cma-dispatcher`. Remove any maintenance exclusion only when both work and [neither version check](https://platform.claude.com/docs/en/managed-agents/self-hosted/kubernetes#choose-your-path) shows `v1alpha1`.

## Uninstall the stack

These steps delete the `cma` and `cma-server` namespaces and everything in them, including Secrets, the sessions’ `/workspace` volumes, and any database. They don’t touch a database outside those namespaces. Before you start, save what you need:

* [Copy the files that you need](https://platform.claude.com/docs/en/managed-agents/self-hosted/restore-a-backup#copy-files), and then return to this page. Every session loses its files, however old it is.
* To use an outside database again, copy its password, the encryption key, and any earlier keys in `CMA_STORE__CREDENTIALS_ENCRYPTION_KEYS_RETIRING`. They’re in the `cma-server-db` and `cma-server-keys` Secrets. If your server values file has `earlierNames: true`, find those Secrets’ names in [Earlier object and command names](https://platform.claude.com/docs/en/managed-agents/self-hosted/upgrade/special-cases#object-names).

If a tool such as Argo CD manages your deployment, turn off its automated sync permanently.

Delete the sandboxes before you uninstall the charts. `helm uninstall` doesn’t stop the sandboxes that the dispatcher made for sessions, and they lose their network access.

If your storage class’s reclaim policy is `Retain`, the disks behind the deleted volumes stay until you delete them.

<Steps>
  <Step title="Stop the dispatcher and delete the sandboxes">
    ```bash
    kubectl -n cma scale deployment/cma-dispatcher --replicas=0
    kubectl -n cma delete sandboxwarmpools --all
    kubectl -n cma delete sandboxclaims --all
    ```

    On GKE, also run this command:

    ```bash
    kubectl -n cma delete sandboxes --all
    ```
  </Step>

  <Step title="Wait until the sandboxes are gone">
    Repeat this command until the sandboxes, their pods, and their volumes are gone:

    ```bash
    kubectl -n cma get sandboxes,pods,pvc
    ```

    Any `cma-egress` pods stay until the next step.
  </Step>

  <Step title="Uninstall the charts and delete the namespaces">
    ```bash
    helm uninstall cma --namespace cma
    helm uninstall cma-server --namespace cma-server
    kubectl delete namespace cma cma-server
    ```
  </Step>
</Steps>

## Next steps

* **Upgrade:** [Upgrade self-hosted Claude Managed Agents](https://platform.claude.com/docs/en/managed-agents/self-hosted/upgrade) has the `helm upgrade` commands.
* **Change other chart values:** See the comments in `kubernetes/server/chart/values.yaml` for the server and `kubernetes/chart/values.yaml` for the sandboxes.
* **Call the API from your code:** See [Call the API on a self-hosted server](https://platform.claude.com/docs/en/managed-agents/self-hosted/call-the-api).
* **Work in a browser:** See [Use the console on your server](https://platform.claude.com/docs/en/managed-agents/self-hosted/console).