---
title: Differences from the hosted service
url: https://platform.claude.com/docs/en/managed-agents/self-hosted/differences
description: See which features only self-hosted Claude Managed Agents has, which hosted features it doesn't have, which behave differently, and which need a server setting first.
---

<Note>
  To request access to self-hosted Claude Managed Agents, contact your Anthropic account team. If you belong to a Claude Console organization that already has access, [sign in to the Claude Console](https://platform.claude.com) and switch to that organization. Then reload this page.
</Note>

A self-hosted Claude Managed Agents server uses the routes, event stream, and error format of the [hosted service](https://platform.claude.com/docs/en/managed-agents/overview), so the SDK works with both. Before you move an application to your server, check it against these main differences.

Features such as web tools and fast mode also [depend on your inference provider](https://platform.claude.com/docs/en/managed-agents/self-hosted/inference-provider/feature-support).

## Features that aren’t available

| Feature | On your server | What to do instead |
| ----- | ----- | ----- |
| [Cloud environments](https://platform.claude.com/docs/en/managed-agents/environments) | Creating one returns a `400` error. | Create a `self_hosted` environment and [deploy workers](https://platform.claude.com/docs/en/managed-agents/self-hosted-sandboxes-workers) for it. |
| The [Messages API](https://platform.claude.com/docs/en/build-with-claude/working-with-messages) and other APIs outside Managed Agents | Requests return a `404` error. | Use a second SDK client that calls the Claude API or your inference provider. |
| [Webhook notifications](https://platform.claude.com/docs/en/managed-agents/webhooks) | No webhooks are sent. | Follow sessions on the [event stream](https://platform.claude.com/docs/en/managed-agents/events-and-streaming) and have workers poll for work. |
| [Session outcomes](https://platform.claude.com/docs/en/managed-agents/define-outcomes) | Defining one returns a `400` error. | Describe the task in a `user.message` event. |
| [Prebuilt skills](https://platform.claude.com/docs/en/managed-agents/skills) (`docx`, `pdf`, `pptx`, and `xlsx`) | An agent that names one is refused. | Upload the [skill’s source](https://github.com/anthropics/skills) as a [custom skill](https://platform.claude.com/docs/en/managed-agents/skills#create-a-custom-skill). |
| [Workload authorization grants](https://platform.claude.com/docs/en/managed-agents/workload-authorization-grants) that Anthropic signs | Your server is its own token issuer. | Have your server [sign a token for each agent](https://platform.claude.com/docs/en/managed-agents/self-hosted/agent-identity#agent-identity). |
| [Dreams](https://platform.claude.com/docs/en/managed-agents/dreams) | Requests return a `404` error. | Remove these calls from your client. |

## Features that need a server setting

These features are off after you install your server. Set up the ones that your application uses before you create its agents.

| Feature | Until you set it up |
| ----- | ----- |
| [MCP servers](https://platform.claude.com/docs/en/managed-agents/self-hosted/mcp-servers) | You can’t save an agent that names an MCP server. |
| [Git repositories](https://platform.claude.com/docs/en/managed-agents/self-hosted/git-repositories) | You can’t create a session with a `github_repository` resource. |
| [Web tools](https://platform.claude.com/docs/en/managed-agents/self-hosted/web-tools) | Agents with the default toolset run without web tools, and you get no error. You can’t save an agent that names a web tool and leaves that tool on. |
| [Environment variable credentials](https://platform.claude.com/docs/en/managed-agents/self-hosted/agent-identity#environment-variable-credentials) | You can’t create an `environment_variable` credential. |
| [Files API](https://platform.claude.com/docs/en/managed-agents/self-hosted/files) | You can’t upload files. Even after setup, clients can’t download uploads, and [workers that you start yourself don’t get files](https://platform.claude.com/docs/en/managed-agents/self-hosted/files#what-works). On Kubernetes, sandboxes get files only after you also [turn on copying](https://platform.claude.com/docs/en/managed-agents/self-hosted/files#copy-on-kubernetes). |

## Features that behave differently

### Resources and workers

Your server has its own database and workers:

* **Your server starts empty:** You can’t import resources or past sessions from the hosted service. Create your agents, skills, vault credentials, and memory stores again and update the IDs in your client.
* **Resources don’t appear in the Claude Console:** View them in the [console on your server](https://platform.claude.com/docs/en/managed-agents/self-hosted/console).
* **Existing workers need reconfiguring:** If you already run self-hosted sandboxes with the hosted service, you can [point the same workers at your server](https://platform.claude.com/docs/en/managed-agents/self-hosted/call-the-api#move-workers-from-the-hosted-service).
* **Sessions start even without a worker:** The [session stalls](https://platform.claude.com/docs/en/managed-agents/self-hosted/troubleshooting#session-stalls) with no error at the first call that needs a worker, so keep one polling each environment. MCP and web tools don’t need a worker.

### Sessions and events

Check the code that sends events and monitors sessions for these differences:

* **Each tool confirmation needs its own request:** Your server returns a `400` error if you send a `user.tool_confirmation` event with another confirmation, a message, or a tool result. This limit doesn’t apply to sessions with async tools.
* **Sessions stay `running` during retries:** The `rescheduling` status never appears, so filtering on it returns nothing. Instead, watch for `session.error` events whose `retry_status` (java, php: `retryStatus`; csharp, go: `RetryStatus`) has the type `retrying`.
* **An agent can be paused:** While an [agent is paused](https://platform.claude.com/docs/en/managed-agents/self-hosted/pause-an-agent), the `status` (csharp, go: `Status`) of its open sessions is an object instead of a string. New sessions, messages, and tool confirmations return a `400` error.
* **List requests can time out under load:** Your server holds the request for up to 60 seconds and then returns a `529` error. Retry after the time in the `retry-after-ms` header. To reduce the load, request smaller pages or send fewer requests at once.
* **Forwarded session metadata can’t change:** If your server forwards metadata keys to get [short-lived gateway tokens](https://platform.claude.com/docs/en/managed-agents/self-hosted/configuration-reference#short-lived-gateway-tokens), set those keys when you create the session. An update that adds, changes, or removes one returns a `400` error.

### Session budgets

[Session budgets](https://platform.claude.com/docs/en/managed-agents/budgets) use your server’s prices, which default to Anthropic’s list prices as of your release. To count running time or to use a budget with your own model ID, [set your own prices](https://platform.claude.com/docs/en/managed-agents/self-hosted/configuration-reference#prices).

### Messages and tool results

Images, documents, and long tool results work differently in these ways:

* **Images and documents sent by URL might not load:** A `url` source in a user message loads if your server calls the Claude API with no model gateway. Otherwise, the model gets only the URL. Use a `base64` source or, for a document, a `text` source.
* **Your server’s web and MCP settings don’t cover images and documents sent by URL:** The Claude API can load them from any site, even with web tools off. A URL can carry data to the site that it names. Check the URLs in messages from untrusted sources before you send them to a session. An organization admin can also [turn off images and PDFs by URL](https://platform.claude.com/docs/en/build-with-claude/vision#turn-off-images-and-pdfs-by-url) in the Claude Console. Do this in the organization that your server’s Developer API key belongs to. The setting applies to every application in that organization.
* **Workers can’t return images or documents by URL:** Your server returns a `400` error for a worker’s tool result that has a `url` source.
* **Long text in a custom tool result is cut without warning:** Return only what the agent needs.
* **Large documents and search results can end the session:** Keep them small enough to fit the model’s context window.
* **Large MCP tool results are refused:** Over the [8 MiB limit](https://platform.claude.com/docs/en/managed-agents/self-hosted/mcp-servers#considerations), the model reads an error instead of the result.

### Vault credentials

On the hosted service, [archiving a vault or credential](https://platform.claude.com/docs/en/managed-agents/vaults#other-operations) purges its secrets. On your server, a secret can remain in these cases:

* **You use a [secret manager](https://platform.claude.com/docs/en/managed-agents/self-hosted/agent-identity#secret-manager), and deletion there fails:** The request to archive or delete still succeeds. Check your server’s log for a failed removal with the credential’s ID and delete that secret yourself.
* **Your secret manager keeps deleted secrets:** In AWS Secrets Manager and Azure Key Vault, you can recover a deleted secret until its recovery period ends.

### Agent features

Check the differences for each feature that your agents use:

* **Your workers sync memory stores:** Prepare the workers as you would for [memory stores in self-hosted sandboxes](https://platform.claude.com/docs/en/managed-agents/self-hosted-sandboxes-memory).
* **Some failed MCP connections aren’t retried:** You might need a new session to [get missing MCP tools back](https://platform.claude.com/docs/en/managed-agents/self-hosted/troubleshooting#mcp-tools-missing).
* **OAuth token refresh needs an allowed host:** [Allow the token endpoint’s host](https://platform.claude.com/docs/en/managed-agents/self-hosted/mcp-servers#oauth), or the agent loses access when its token expires.
* **Dynamic workflows run agents’ scripts inside your server:** This beta feature is on by default, so decide whether to [keep dynamic workflows on](https://platform.claude.com/docs/en/managed-agents/self-hosted/dynamic-workflows).
* **Scheduled deployments have extra limits:** Check [what a scheduled deployment can use](https://platform.claude.com/docs/en/managed-agents/self-hosted/scheduled-deployments#create) and when [runs are late or skipped](https://platform.claude.com/docs/en/managed-agents/self-hosted/scheduled-deployments#late-and-skipped-runs).
* **Agents call async tools directly:** On your server, an agent with [async tools](https://platform.claude.com/docs/en/managed-agents/async-tools) makes each call itself instead of writing a script. With a model gateway or Amazon Bedrock in AWS GovCloud, create sessions without async tools.

## Features that only your server has

| Optional feature | What you can do |
| ----- | ----- |
| [Choice of inference provider](https://platform.claude.com/docs/en/managed-agents/self-hosted/inference-provider) | Send model calls to the Claude API, a cloud provider, or your own model gateway. |
| [Single sign-on](https://platform.claude.com/docs/en/managed-agents/self-hosted/configure#single-sign-on) | Accept tokens from your OpenID Connect identity provider and assign roles by group. The server API key keeps working. |
| [Secret manager](https://platform.claude.com/docs/en/managed-agents/self-hosted/agent-identity#secret-manager) | Store the secrets of new vault credentials in your own secret manager instead of the database. |
| [Agent tokens](https://platform.claude.com/docs/en/managed-agents/self-hosted/agent-identity#agent-identity) | Send a short-lived, signed token with an agent’s MCP calls so that the receiver can verify which agent is calling. |

## Next steps

<CardGroup cols={2}>
  <Card title="Call the API on a self-hosted server" icon="code-brackets" href="https://platform.claude.com/docs/en/managed-agents/self-hosted/call-the-api">
    Point your client at your server and start a session.
  </Card>
</CardGroup>