---
title: Keep a pause through a database restore
url: https://platform.claude.com/docs/en/managed-agents/self-hosted/keep-a-pause-through-a-database-restore
description: Learn how to keep agents paused when you restore the database of a self-hosted Claude Managed Agents server.
---

<Note>
  To request access to self-hosted Claude Managed Agents, contact your Anthropic account team. If you belong to a Claude Console organization that already has access, [sign in to the Claude Console](https://platform.claude.com) and switch to that organization. Then reload this page.
</Note>

A restore undoes each pause, forced stop, archive, and delete that came after the backup. Keep sandboxes from starting until you repeat them.

## Before you begin

You need an administrator’s credential and a terminal, set up as for [pausing an agent](https://platform.claude.com/docs/en/managed-agents/self-hosted/pause-an-agent#before-you-begin).

## Keep the pause

These steps restore your backup and pause the agents again before any sandbox starts:

<Steps>
  <Step title="Stop what starts work, and list the paused agents">
    If a tool such as Argo CD manages your deployment, turn off its automated sync, or it can undo your changes and restart what you stop. Leave it off until everything runs again and the tool’s source matches what you deployed.

    Before the restore, stop your own workers, the applications that call the server, and what starts sandboxes. On Docker Compose, stop the `sandbox` service. On Kubernetes, scale each `cma-dispatcher` Deployment to 0. Pods keep running, so [stop each sandbox](https://platform.claude.com/docs/en/managed-agents/self-hosted/stop-a-sandbox) that you suspect.

    Last, read every page of [`GET /v1/agents?include_archived=true`](https://platform.claude.com/docs/en/api/beta/agents/list) on your server as an administrator, and note each agent whose `status.type` is `pausing` or `paused`. If no server runs, first start the new release’s servers as in step 4. If they can’t start, wait until step 5 to read the list.
  </Step>

  <Step title="Revoke credentials that can’t wait">
    If the agent must not use a vault credential even for a few minutes, revoke it at the service that issued it. [Unfinished turns](https://platform.claude.com/docs/en/managed-agents/self-hosted/pause-an-agent#end-unfinished-turns) can restart as soon as the servers start, with their model and MCP calls.
  </Step>

  <Step title="Restore the backup">
    Follow [Restore a database backup](https://platform.claude.com/docs/en/managed-agents/self-hosted/restore-a-backup) but stop before its “Start the old server” step. On Kubernetes, read the list of agents again just before you stop the servers.
  </Step>

  <Step title="Start only the servers">
    If you’ve rotated the encryption key since the backup, [give your server both keys](https://platform.claude.com/docs/en/managed-agents/self-hosted/troubleshooting#encryption-key). Then, start only the servers:

    * **Docker Compose:** If you replaced the server API key, first set `CMA_SERVER__API_KEY` to the new key in the `.env` file of the release that you’re starting. Otherwise, the old key works again. Then, start the `cma-server` service, not the whole stack. Compose passes `ANTHROPIC_API_KEY`, `ANTHROPIC_AUTH_TOKEN`, and `ANTHROPIC_BASE_URL` to that service, so use a terminal where they aren’t set. If you exported `COMPOSE_FILE` for the stack, export it there too. If you use `docker-compose.scale.yml`, start its load balancer, `lb`, too.

    * **Kubernetes:** Don’t upgrade the sandbox chart until step 8, because that starts sandboxes.

      If you use autoscaling, the usual `helm upgrade` doesn’t start stopped servers. To start them, follow the two steps in [Autoscaled servers](https://platform.claude.com/docs/en/managed-agents/self-hosted/upgrade/special-cases#autoscaling).

      Run `helm upgrade` on the server chart. If [`helm upgrade` fails although the servers are ready](https://platform.claude.com/docs/en/managed-agents/self-hosted/troubleshooting#if-the-key-check-fails), fix that before you continue.
  </Step>

  <Step title="Pause agents again">
    As an administrator, [pause agents again](https://platform.claude.com/docs/en/managed-agents/self-hosted/pause-an-agent#pause-the-agent).

    * **You read the list in step 1:** Pause each agent that you noted.
    * **You couldn’t read it:** Read it now, and note each agent whose `status.type` is `pausing` or `paused`. The list lacks the pauses that came after the backup, so pause every agent, including archived agents. Later, [unpause an agent](https://platform.claude.com/docs/en/managed-agents/self-hosted/pause-an-agent#unpause-the-agent) that you didn’t note only if you’re sure that it wasn’t paused before the restore.

    Then, in both cases, [repeat each forced stop](https://platform.claude.com/docs/en/managed-agents/self-hosted/stop-a-sandbox#stop-a-sandbox) and [redo your other later changes](https://platform.claude.com/docs/en/managed-agents/self-hosted/restore-a-backup#after-a-restore), such as revoking keys. Archive each session that ended after the backup and delete again each one that you deleted.

    A `running` session refuses both, and an `idle` one with a queued message can refuse the archive. Pause its agent, and try again when the agent is `paused`. If you interrupt the session instead, the agent can answer a queued message again. If you read the list in step 1 and didn’t note or archive that agent, [unpause the agent](https://platform.claude.com/docs/en/managed-agents/self-hosted/pause-an-agent#unpause-the-agent) after the last archive and delete.

    Keep your workers stopped until step 8 and your applications stopped until step 9.
  </Step>

  <Step title="Copy files">
    [Copy the `/workspace` files](https://platform.claude.com/docs/en/managed-agents/self-hosted/pause-an-agent#files-in-workspace) of the sessions that you just archived and of sessions that are newer than the backup. They lose those files after sandboxes start.
  </Step>

  <Step title="Protect the volumes">
    Note your usual value of `CMA_SANDBOX_WORKSPACE_KEEP` in `.env` or of `dispatcher.retentionDays` in each sandbox values file, if you set one. These cases change what you note:

    * If you’re rolling back, the old release’s files can lack it or hold an older value. So, read it in the newer release’s `.env`, or run `helm get values <release> --namespace <namespace>` for each release of the sandbox chart.
    * If you read a temporary `0`, such as one for a pause, a rollback, or a restore, note the value from before that.
    * If you can’t find the value, note `0`, unless you’re sure that nobody set one.

    Then, set the value to `0` in the files of the release that you’re starting, even if they lack the line. Otherwise, idle sessions can lose `/workspace` at the start.

    If you export the variable in a terminal, it overrides `.env`, so note that value instead, and unset it in the terminal of step 4.
  </Step>

  <Step title="Start workers and sandboxes">
    Start your workers again. Then, start sandboxes in a way that applies that value:

    * **Docker Compose:** Run `docker compose up --build -d` from the terminal of step 4. `docker compose start` keeps the old value.
    * **Kubernetes:** Run `helm upgrade` on each release of the sandbox chart, which starts its dispatcher. If the command stops on a conflict over `.spec.replicas` alone, run it again with `--force-conflicts`. Don’t scale the dispatcher up first, and don’t use `helm rollback`, which can raise the value again.
  </Step>

  <Step title="Finish the restore">
    Start a session with an agent that isn’t paused. If it can run a command, start your applications again. Ask the creators of any scheduled deployments that you paused to unpause those that they still want. If you use the Files API, list the files whose contents are gone. Run `cma-server files audit` as the [documentation in the new archive](https://platform.claude.com/docs/en/managed-agents/self-hosted#where-to-start) shows.

    The database whose name ends in `_upgraded` still holds what clients wrote after the backup. Drop it once you no longer need that.
  </Step>

  <Step title="Set the value back later">
    Set the value back only after [your usual limit](https://platform.claude.com/docs/en/managed-agents/self-hosted/pause-an-agent#files-in-workspace) has passed since the restore. On [some older releases](https://platform.claude.com/docs/en/managed-agents/self-hosted/roll-back#turn-idle-cleanup-back-on), also wait until you upgrade again. Sessions that have been idle for longer then lose `/workspace`, so first [reset the idle time](https://platform.claude.com/docs/en/managed-agents/self-hosted/pause-an-agent#files-in-workspace) of those that you unpaused.

    Then, in the files of the release that runs at that time, set each value that you noted in step 7. Where you noted none, remove the setting from `.env`, so that the default applies. On Kubernetes, `0` is the default, so leave it.

    Apply the change:

    * **Docker Compose:** Applying the value stops the sandboxes that are running. Work in that release’s Compose directory, in a terminal where `ANTHROPIC_API_KEY`, `ANTHROPIC_AUTH_TOKEN`, `ANTHROPIC_BASE_URL`, and `CMA_SANDBOX_WORKSPACE_KEEP` aren’t set. If you exported `COMPOSE_FILE` for the stack, export it there too. Then, run `docker compose up --build -d`.
    * **Kubernetes:** From the top directory of that release’s archive, run `helm upgrade` for the sandbox chart with that release’s values files, as in step 8.
  </Step>
</Steps>