---
title: Pause an agent on your server
url: https://platform.claude.com/docs/en/managed-agents/self-hosted/pause-an-agent
description: Learn how to pause and unpause an agent on a self-hosted Claude Managed Agents server, and what a pause doesn't stop.
---

<Note>
  To request access to self-hosted Claude Managed Agents, contact your Anthropic account team. If you belong to a Claude Console organization that already has access, [sign in to the Claude Console](https://platform.claude.com) and switch to that organization. Then reload this page.
</Note>

An agent that should only update dependencies starts to delete files and push to other branches, and several of its sessions are still running. You need it to stop now, before you know why.

On your self-hosted Claude Managed Agents server, you can pause the agent. A pause interrupts the agent’s running sessions and refuses new work until you unpause the agent. It can’t stop a compromised sandbox, so you might also need to [stop the sandbox](https://platform.claude.com/docs/en/managed-agents/self-hosted/stop-a-sandbox) yourself.

The SDK and the `ant` CLI have no method for pausing an agent, so the pause and unpause examples are HTTP requests.

## Before you begin

To send the requests on this page, you need these:

* The single sign-on token of [an administrator or the agent’s creator](https://platform.claude.com/docs/en/managed-agents/self-hosted/configure#what-each-role-can-do). The [terminal login](https://platform.claude.com/docs/en/managed-agents/self-hosted/configure#let-developers-log-in-from-a-terminal) command prints a token if you add `-print-env`. Give it the server’s `https://` address or a port forward to `127.0.0.1`.
* The server API key in place of a token, if your server has no [single sign-on](https://platform.claude.com/docs/en/managed-agents/self-hosted/configure) or you can’t get a token. Your [single sign-on settings](https://platform.claude.com/docs/en/managed-agents/self-hosted/configuration-reference#single-sign-on) can refuse the key.
* A terminal that [points at your server](https://platform.claude.com/docs/en/managed-agents/self-hosted/call-the-api#point-your-client-at-your-server). If you use a token, unset `ANTHROPIC_API_KEY` there, and set `ANTHROPIC_AUTH_TOKEN` to the token.

## Pause the agent

<Warning>
  A pause ends the sandboxes of the agent’s sessions, idle ones included, and of coordinators’ sessions where the agent is running a command. Unpausing doesn’t bring back their processes, logs, or files outside a `/workspace` volume.
</Warning>

If the console on your server shows [risk detection](https://platform.claude.com/docs/en/managed-agents/self-hosted/risk-detection), you can use the console instead for an agent that isn’t archived or paused. Under **Agents**, open the agent and check its ID in the URL. Then, click **Pause agent** and confirm.

Send the request with your agent’s ID. The `x-api-key` header in the examples holds the server API key, because a server has no single sign-on by default. With a token, send `Authorization: Bearer $ANTHROPIC_AUTH_TOKEN` instead of that header, here and in later requests:

```bash
curl "$ANTHROPIC_BASE_URL/v1/agents/agent_local_011CYm1BLqPXpQRk5khsSXrs/pause" \
  -sS \
  --fail-with-body \
  -X POST \
  -H "x-api-key: $ANTHROPIC_API_KEY" \
  -H "anthropic-version: 2026-10-21" \
  -H "anthropic-beta: managed-agents-2026-04-01"
```

The response is the agent with a `status` object, shortened here:

```json
{
  "id": "agent_local_011CYm1BLqPXpQRk5khsSXrs",
  "type": "agent",
  "status": {
    "type": "pausing",
    "paused_reason": {
      "type": "manual",
      "paused_by": { "type": "api_actor", "api_key_id": "server" },
      "paused_at": "2026-11-30T19:47:31.371070Z"
    }
  }
}
```

During the pause, your clients see changes such as these:

* **Requests:** New sessions, messages, and tool confirmations get a `400` error whose `error.details.error_code` is `agent_paused`. So do new sessions of a coordinator that [lists the agent as a subagent](https://platform.claude.com/docs/en/managed-agents/multiagent-orchestration#predefined-and-inline-agents). The server still accepts tool results unless the request also has an interrupt.
* **Session status:** For each session that hasn’t ended, the `status` (csharp, go: `Status`) field in the response is an object like the agent’s, not a string. The C#, Java, PHP, Ruby, and Rust SDKs can throw an error when your code reads it. The next example reads it safely.

The server API key counts as an administrator. With the built-in roles, only an administrator can lift a pause that an administrator set. If an administrator pauses an agent that a non-administrator already paused, the pause becomes the administrator’s.

### Check the result

Run this example until the agent’s `status.type` is `paused`, usually within 30 seconds. It also lists the agent’s sessions, but only an administrator sees all of them:

<CodeGroup>
  ```bash cURL
  curl "$ANTHROPIC_BASE_URL/v1/agents/agent_local_011CYm1BLqPXpQRk5khsSXrs" \
    -sS \
    --fail-with-body \
    -H "x-api-key: $ANTHROPIC_API_KEY" \
    -H "anthropic-version: 2026-10-21" \
    -H "anthropic-beta: managed-agents-2026-04-01"

  # Pass next_page back as the page query parameter to fetch the next page.
  curl "$ANTHROPIC_BASE_URL/v1/sessions?agent_id=agent_local_011CYm1BLqPXpQRk5khsSXrs&include_archived=true" \
    -sS \
    --fail-with-body \
    -H "x-api-key: $ANTHROPIC_API_KEY" \
    -H "anthropic-version: 2026-10-21" \
    -H "anthropic-beta: managed-agents-2026-04-01"
  ```

  ```bash CLI
  ant beta:agents retrieve --agent-id agent_local_011CYm1BLqPXpQRk5khsSXrs

  ant beta:sessions list --agent-id agent_local_011CYm1BLqPXpQRk5khsSXrs --include-archived
  ```

  ```python Python
  client = Anthropic()

  agent = client.beta.agents.retrieve("agent_local_011CYm1BLqPXpQRk5khsSXrs")
  print(agent.to_dict().get("status"))

  for session in client.beta.sessions.list(agent_id=agent.id, include_archived=True):
      print(session.id, session.environment_id, session.status)
  ```

  ```typescript TypeScript
  const client = new Anthropic();

  const agent = await client.beta.agents.retrieve("agent_local_011CYm1BLqPXpQRk5khsSXrs");
  console.log(agent);

  for await (const session of client.beta.sessions.list({
    agent_id: agent.id,
    include_archived: true
  })) {
    console.log(session.id, session.environment_id, session.status);
  }
  ```

  ```csharp C#
  AnthropicClient client = new();

  var agent = await client.Beta.Agents.Retrieve("agent_local_011CYm1BLqPXpQRk5khsSXrs");
  Console.WriteLine(agent.RawData.GetValueOrDefault("status"));

  var sessions = await client.Beta.Sessions.List(
      new() { AgentID = agent.ID, IncludeArchived = true }
  );
  await foreach (var session in sessions.Paginate())
  {
      Console.WriteLine($"{session.ID} {session.EnvironmentID} {session.RawData["status"]}");
  }
  ```

  ```go Go
  client := anthropic.NewClient()
  ctx := context.Background()

  agent, err := client.Beta.Agents.Get(
  	ctx,
  	"agent_local_011CYm1BLqPXpQRk5khsSXrs",
  	anthropic.BetaAgentGetParams{},
  )
  if err != nil {
  	panic(err)
  }
  fmt.Println(agent.RawJSON())

  sessions := client.Beta.Sessions.ListAutoPaging(ctx, anthropic.BetaSessionListParams{
  	AgentID:         anthropic.String(agent.ID),
  	IncludeArchived: anthropic.Bool(true),
  })
  for sessions.Next() {
  	session := sessions.Current()
  	fmt.Println(session.ID, session.EnvironmentID, session.JSON.Status.Raw())
  }
  if err := sessions.Err(); err != nil {
  	panic(err)
  }
  ```

  ```java Java
  import com.anthropic.models.beta.sessions.SessionListParams;

  void main() {
      AnthropicClient client = AnthropicOkHttpClient.fromEnv();

      var agent = client.beta().agents().retrieve("agent_local_011CYm1BLqPXpQRk5khsSXrs");
      IO.println(agent);

      var params = SessionListParams.builder()
          .agentId(agent.id())
          .includeArchived(true)
          .build();
      for (var session : client.beta().sessions().list(params).autoPager()) {
          IO.println(session.id() + " " + session.environmentId() + " " + session._status());
      }
  }
  ```

  ```php PHP
  $client = new Client();

  $agent = $client->beta->agents->retrieve('agent_local_011CYm1BLqPXpQRk5khsSXrs');
  echo json_encode($agent) . "\n";

  $sessions = $client->beta->sessions->list(agentID: $agent->id, includeArchived: true);
  foreach ($sessions->pagingEachItem() as $session) {
      $status = json_encode($session->toProperties()['status']);
      echo "{$session->id} {$session->environmentID} {$status}\n";
  }
  ```

  ```ruby Ruby
  client = Anthropic::Client.new

  agent = client.beta.agents.retrieve("agent_local_011CYm1BLqPXpQRk5khsSXrs")
  puts agent[:status].inspect

  sessions = client.beta.sessions.list(agent_id: agent.id, include_archived: true)
  sessions.auto_paging_each do |session|
    puts "#{session.id} #{session.environment_id} #{session[:status]}"
  end
  ```

  ```rust Rust
  let client = Client::from_env()?;

  let agents = client.beta().agents();
  let agent = agents
      .retrieve("agent_local_011CYm1BLqPXpQRk5khsSXrs")
      .await?;
  println!("{}", serde_json::to_value(&agent)?["status"]);

  let params = SessionListParams::new()
      .agent_id(&agent.id)
      .include_archived(true);
  let call = client.beta().sessions().list(params);
  // unvalidated() accepts a session whose status isn't a string.
  let mut sessions = call.unvalidated().auto_pager();
  while let Some(session) = sessions.try_next().await? {
      let status = serde_json::to_value(&session)?["status"].take();
      println!("{} {} {status}", session.id()?, session.environment_id()?);
  }
  ```
</CodeGroup>

The console on your server can show the agent’s sessions as **Idle**, even when it labels the agent **Pausing…** or **Paused**.

`paused` covers only what the server has recorded about the agent’s own sessions. [Some work can continue](https://platform.claude.com/docs/en/managed-agents/self-hosted/pause-an-agent#what-a-pause-doesnt-stop), so check which containers or pods still run. A sandbox can outlast `paused` in these cases:

* Its session is terminated, archived, or deleted.
* Its worker lost contact with the server.
* Someone [force-stopped its work item](https://platform.claude.com/docs/en/managed-agents/self-hosted/stop-a-sandbox#stop-a-sandbox), which code in the sandbox can do.

For when and how to stop one yourself, see [Stop a sandbox on your server](https://platform.claude.com/docs/en/managed-agents/self-hosted/stop-a-sandbox).

## Unpause the agent

When you follow a linked page, send its requests to `$ANTHROPIC_BASE_URL`, not to `https://api.anthropic.com`. Otherwise, you send your token or your server’s key to Anthropic.

Check these points first:

* **Status:** Wait for `paused`. Otherwise, a worker can run an open tool call with no message from your client, or the agent can answer an earlier message. Custom tool calls and calls that wait for approval can stay open at `paused`.
* **Sandboxes:** [Stop each sandbox](https://platform.claude.com/docs/en/managed-agents/self-hosted/stop-a-sandbox) that you suspect. A sandbox that still runs can regain Git and gateway access.
* **Repeated calls:** After the next message, an interrupted call can run again in a sandbox with the same `/workspace`.
* **Tools:** Existing sessions keep the tools that they started with. If you changed the agent’s tools, [update each session’s tools](https://platform.claude.com/docs/en/managed-agents/session-operations#updating-the-agent-configuration) while the agent is `paused`, or [archive the session](https://platform.claude.com/docs/en/managed-agents/session-operations#archiving-a-session).
* **Archiving:** Archiving a session prevents a repeated call, but you can’t undo it, and the session can lose `/workspace` at the stack’s next check, which can come at once. To do it, follow [all the stop steps](https://platform.claude.com/docs/en/managed-agents/self-hosted/stop-a-sandbox), copy the files, and [archive the session](https://platform.claude.com/docs/en/managed-agents/session-operations#archiving-a-session). With the built-in roles, only an administrator can archive it during an administrator’s pause.
* **Unfinished turns:** If a session’s last model call failed or came back empty, the next message can make the server repeat it. The agent can then call tools before it reads that message. A late or repeated tool result can also restart a failed model call. Archiving the session prevents both. Otherwise, hold back your applications and your own workers until you [end those turns](https://platform.claude.com/docs/en/managed-agents/self-hosted/pause-an-agent#end-unfinished-turns).
* **Scheduled deployments:** The agent’s [scheduled deployments](https://platform.claude.com/docs/en/managed-agents/self-hosted/scheduled-deployments) start sessions again after you unpause. Pause or archive any that you don’t want to run.
* **Workflow runs:** If a run ends after you unpause, such as at its time limit, the agent can start a turn with no message. To prevent that, [end each session’s runs](https://platform.claude.com/docs/en/managed-agents/self-hosted/dynamic-workflows#end-a-run) and wait until they leave the list of open runs.
* **Files:** A session that is past its idle limit can lose `/workspace` soon after you unpause. [Reset its idle time](https://platform.claude.com/docs/en/managed-agents/self-hosted/pause-an-agent#files-in-workspace) first.
* **Risk detection:** Only an administrator can lift an [automatic pause](https://platform.claude.com/docs/en/managed-agents/self-hosted/risk-detection#pause-agents-automatically), and the next check can pause the agent again. The console calls unpausing **Resume**.

Then, send the request:

```bash
curl "$ANTHROPIC_BASE_URL/v1/agents/agent_local_011CYm1BLqPXpQRk5khsSXrs/unpause" \
  -sS \
  --fail-with-body \
  -X POST \
  -H "x-api-key: $ANTHROPIC_API_KEY" \
  -H "anthropic-version: 2026-10-21" \
  -H "anthropic-beta: managed-agents-2026-04-01"
```

The response is the agent with a `status.type` of `active`. Each of its own sessions waits for a message or for the answer to an open call unless one of the session’s workflow runs ends. A coordinator’s session can run the agent’s work at once.

Workflow runs that paused with the agent stay paused, and that time counts toward their time limits. To continue a run, send its session a message that asks the agent to resume it.

### End unfinished turns

After you unpause, follow these steps as an administrator for [each of the agent’s sessions](https://platform.claude.com/docs/en/managed-agents/self-hosted/pause-an-agent#check-the-result) that hasn’t ended. Include the sessions of coordinators that use the agent and aren’t paused.

<Steps>
  <Step title="Interrupt the session">
    Send a [`user.interrupt` event](https://platform.claude.com/docs/en/managed-agents/events-and-streaming#interrupt-the-agent) by itself. It closes open tool calls, but the agent can then answer an earlier message and call tools.
  </Step>

  <Step title="Read the status and events">
    Wait a few seconds, and then read the session’s status. [List its events](https://platform.claude.com/docs/en/managed-agents/events-and-streaming#list-past-events) with `order` (csharp, go: `Order`) set to `desc`, which puts the newest first.
  </Step>

  <Step title="Repeat as needed">
    Repeat these steps until the session is `idle` and no `session.thread_status_running` event is newer than the last interrupt. Also, stop if the session is `idle` and the `stop_reason.type` of its newest `session.status_idle` event is `budget_reached`.
  </Step>
</Steps>

A session at its budget [can continue its turn](https://platform.claude.com/docs/en/managed-agents/budgets#resume-a-session-at-its-budget) when someone raises or removes the budget. Archiving prevents that and needs no new pause, but you can’t undo it, and the session can lose `/workspace`. If that turn must not continue, [copy the session’s files](https://platform.claude.com/docs/en/managed-agents/self-hosted/pause-an-agent#files-in-workspace), and then [archive the session](https://platform.claude.com/docs/en/managed-agents/session-operations#archiving-a-session). After the last session, start your applications and workers again.

## What a pause doesn’t stop

In these cases, work can continue after a pause:

| Case | What can continue | What to do |
| ----- | ----- | ----- |
| Running commands | The release’s sandbox images usually end them at once, or within about 30 seconds if the worker still responds. Other workers can finish them. | [Stop the sandbox](https://platform.claude.com/docs/en/managed-agents/self-hosted/stop-a-sandbox), and check whether the last tool calls took effect. |
| Queued commands and file writes | While the agent is `pausing`, any worker can start a queued command or file write, even one that the session history shows as interrupted. | Stop the sandbox, and check whether the last tool calls took effect. |
| Background processes | They run until the session’s container or pod ends. If a worker runs outside a container or pod, the processes can keep running after the worker ends. | Stop the sandbox. |
| MCP and custom tool calls | Calls already sent can finish, even if the session history shows them as interrupted. Your application can start a custom tool call, even at `paused`. | Stop your application, and check the tool’s own records. |
| Tool listings and web tools | MCP tool listings can retry. Web searches and fetches can run without appearing in the history. | Check the tool’s own records. |
| Git transfers | Transfers through the server end within about 10 seconds. | Stop the sandbox to end them sooner. |
| [Egress gateway](https://platform.claude.com/docs/en/managed-agents/self-hosted/agent-identity#environment-variable-credentials) traffic | The gateway can send credentials for 1 minute and keep connections for 2 minutes. | Stop the sandbox to end its traffic sooner. |
| Memory store writes | The worker’s token can write for up to an hour, even at `paused`. | Do [all the steps to stop the sandbox](https://platform.claude.com/docs/en/managed-agents/self-hosted/stop-a-sandbox), and [audit memory changes](https://platform.claude.com/docs/en/managed-agents/memory#audit-memory-changes). |
| Work as a subagent | The coordinator’s session isn’t paused. Its sandbox can keep its access, and the subagent’s calls can start or finish, even at `paused`. | Pause each coordinator whose sessions have the agent in `agent.multiagent` (csharp, go: `Agent.Multiagent`). |
| A database restore | A pause request or forced stop that’s newer than the backup is lost, so agents can work again. | See [Keep a pause through a database restore](https://platform.claude.com/docs/en/managed-agents/self-hosted/keep-a-pause-through-a-database-restore). |

The [list of the agent’s sessions](https://platform.claude.com/docs/en/managed-agents/self-hosted/pause-an-agent#check-the-result) leaves out the sessions of coordinators that use the agent as a subagent.

## Files in `/workspace`

If a session has no `/workspace` volume, its files go with its sandbox. A pause doesn’t protect the volumes of terminated, archived, and deleted sessions, which can lose them at any time. It doesn’t protect a coordinator that you didn’t pause, either.

Copy files from the running container or pod, or mount the volume read-only. On Docker Compose, the volume’s name is `<project>-ws-<session-id>`, and on Kubernetes, it’s `workspace-<sandbox-name>`. Use a tool that doesn’t follow symbolic links, such as `tar`. Check that the copy printed no error and that `tar -tf` lists the files that you expect. Unpack it in an empty folder.

Idle time can keep counting during a pause:

* **Docker Compose:** The next check after you unpause, hourly or at a restart, can delete a volume that is past the idle limit. `CMA_SANDBOX_WORKSPACE_KEEP` in `.env` sets it, and the default is 7 days.
* **Kubernetes:** The days of [`dispatcher.retentionDays`](https://platform.claude.com/docs/en/managed-agents/self-hosted/kubernetes#free-a-sessions-volume) restart from zero only if the dispatcher recorded the pause. It checks every 5 minutes, and it records a pause only while the setting is above `0`. If you don’t run the latest release, check [whether this setting can delete files during a pause](https://platform.claude.com/docs/en/managed-agents/self-hosted/upgrade#from-0-17-0).

To reset the idle time, as an administrator, send an [update session request](https://platform.claude.com/docs/en/api/beta/sessions/update) with no changes to each session that is idle or `paused`. For a paused agent, wait for `paused`, and send the requests just before you unpause:

<CodeGroup>
  <CodeGroupItem>
    Send this request once for each session:

    ```bash cURL
    curl "$ANTHROPIC_BASE_URL/v1/sessions/sesn_local_011CZkZAtmR3yMPDzynEDxu7" \
      -sS \
      --fail-with-body \
      -H "x-api-key: $ANTHROPIC_API_KEY" \
      -H "anthropic-version: 2026-10-21" \
      -H "anthropic-beta: managed-agents-2026-04-01" \
      -H "content-type: application/json" \
      -d '{}'
    ```
  </CodeGroupItem>

  <CodeGroupItem>
    Send this request once for each session:

    ```bash CLI
    ant beta:sessions update --session-id sesn_local_011CZkZAtmR3yMPDzynEDxu7
    ```
  </CodeGroupItem>

  ```python Python
  client = Anthropic()

  for session in client.beta.sessions.list(
      agent_id="agent_local_011CYm1BLqPXpQRk5khsSXrs", statuses=["idle"]
  ):
      print(session.id, client.beta.sessions.update(session.id).updated_at)
  ```

  ```typescript TypeScript
  const client = new Anthropic();

  for await (const session of client.beta.sessions.list({
    agent_id: "agent_local_011CYm1BLqPXpQRk5khsSXrs",
    statuses: ["idle"]
  })) {
    const updated = await client.beta.sessions.update(session.id, {});
    console.log(updated.id, updated.updated_at);
  }
  ```

  ```csharp C#
  using Anthropic.Models.Beta.Sessions;

  AnthropicClient client = new();

  var sessions = await client.Beta.Sessions.List(
      new() { AgentID = "agent_local_011CYm1BLqPXpQRk5khsSXrs", Statuses = [Status.Idle] }
  );
  await foreach (var session in sessions.Paginate())
  {
      var updated = await client.Beta.Sessions.Update(session.ID);
      Console.WriteLine($"{updated.ID} {updated.UpdatedAt:O}");
  }
  ```

  ```go Go
  client := anthropic.NewClient()
  ctx := context.Background()

  sessions := client.Beta.Sessions.ListAutoPaging(ctx, anthropic.BetaSessionListParams{
  	AgentID:  anthropic.String("agent_local_011CYm1BLqPXpQRk5khsSXrs"),
  	Statuses: []string{"idle"},
  })
  for sessions.Next() {
  	updated, err := client.Beta.Sessions.Update(
  		ctx,
  		sessions.Current().ID,
  		anthropic.BetaSessionUpdateParams{},
  	)
  	if err != nil {
  		panic(err)
  	}
  	fmt.Println(updated.ID, updated.UpdatedAt)
  }
  if err := sessions.Err(); err != nil {
  	panic(err)
  }
  ```

  ```java Java
  import com.anthropic.models.beta.sessions.SessionListParams;

  void main() {
      AnthropicClient client = AnthropicOkHttpClient.fromEnv();

      var params = SessionListParams.builder()
          .agentId("agent_local_011CYm1BLqPXpQRk5khsSXrs")
          .addStatus(SessionListParams.Status.IDLE)
          .build();
      for (var session : client.beta().sessions().list(params).autoPager()) {
          var updated = client.beta().sessions().update(session.id());
          IO.println(updated.id() + " " + updated.updatedAt());
      }
  }
  ```

  ```php PHP
  $client = new Client();

  $sessions = $client->beta->sessions->list(
      agentID: 'agent_local_011CYm1BLqPXpQRk5khsSXrs',
      statuses: ['idle'],
  );
  foreach ($sessions->pagingEachItem() as $session) {
      $updated = $client->beta->sessions->update($session->id);
      echo "{$updated->id} {$updated->updatedAt->format('c')}\n";
  }
  ```

  ```ruby Ruby
  client = Anthropic::Client.new

  sessions = client.beta.sessions.list(
    agent_id: "agent_local_011CYm1BLqPXpQRk5khsSXrs",
    statuses: [:idle]
  )
  sessions.auto_paging_each do |session|
    updated = client.beta.sessions.update(session.id)
    puts "#{updated.id} #{updated.updated_at}"
  end
  ```

  ```rust Rust
  use anthropic::{
      Client,
      types::beta::sessions::{BetaManagedAgentsSessionStatus, SessionListParams},
  };

  #[tokio::main]
  async fn main() -> anthropic::Result<()> {
      let client = Client::from_env()?;

      let sessions = client.beta().sessions();
      let params = SessionListParams::new()
          .agent_id("agent_local_011CYm1BLqPXpQRk5khsSXrs")
          .add_status(BetaManagedAgentsSessionStatus::Idle);
      // unvalidated() accepts a session whose status isn't a string.
      let mut idle = sessions.list(params).unvalidated().auto_pager();
      while let Some(session) = idle.try_next().await? {
          let updated = sessions.update(session.id()?).unvalidated().await?;
          println!("{} {}", updated.id()?, updated.updated_at()?);
      }
      Ok(())
  }
  ```
</CodeGroup>