---
title: Run sandboxes under runc
url: https://platform.claude.com/docs/en/managed-agents/self-hosted/kubernetes/runc
description: Set up sandboxes as ordinary containers on Kubernetes nodes that can't run gVisor or Kata.
---

<Note>
  To request access to self-hosted Claude Managed Agents, contact your Anthropic account team. If you belong to a Claude Console organization that already has access, [sign in to the Claude Console](https://platform.claude.com) and switch to that organization. Then reload this page.
</Note>

On Kubernetes, self-hosted Claude Managed Agents uses a sandboxed runtime, gVisor or Kata, to separate agents’ commands from the node’s kernel. Anthropic recommends that you use one. If your nodes can run neither, you can run sandboxes under `runc`, the standard container runtime.

## Before you begin

<Warning>
  Under `runc`, agents’ commands share the node’s kernel. A flaw in that kernel can give an agent control of the node and every pod on it.
</Warning>

To run sandboxes under `runc`, you need the following:

* **A cluster outside Google Kubernetes Engine (GKE):** Apart from the sandboxed runtime, it must meet the [requirements for other clusters](https://platform.claude.com/docs/en/managed-agents/self-hosted/kubernetes#other-clusters).
* **Nodes for sandboxes alone:** Run no other workloads on them.
* **Your sandbox values file:** Its `platform` must be `eks`, `aks`, or `generic`. For a first install, follow [Install the stack](https://platform.claude.com/docs/en/managed-agents/self-hosted/kubernetes#install-the-stack) until you save `cma-values.yaml`. Stop before the last `helm install`.

## Set up `runc`

A Kubernetes RuntimeClass selects both the runtime and the nodes for sandbox pods. To create one for `runc` and use it, follow these steps:

<Steps>
  <Step title="Reserve the sandbox nodes">
    Give each sandbox node the label `cma.anthropic.com/sandbox-node=true` and the taint `cma.anthropic.com/sandbox-node=true:NoSchedule`, which keeps other pods off it.
  </Step>

  <Step title="Create the RuntimeClass">
    Save this definition as `runc.yaml` and run `kubectl apply -f runc.yaml`. Keep the `scheduling` block, because without it sandboxes can run beside your other workloads.

    ```yaml
    apiVersion: node.k8s.io/v1
    kind: RuntimeClass
    metadata:
      name: runc
    handler: runc
    scheduling:
      nodeSelector:
        cma.anthropic.com/sandbox-node: "true"
      tolerations:
        - key: cma.anthropic.com/sandbox-node
          operator: Equal
          value: "true"
          effect: NoSchedule
    ```
  </Step>

  <Step title="Name the class in the sandbox values file">
    Add these values to `cma-values.yaml`. On Amazon EKS, `create: false` stops the chart from creating a class of its own.

    ```yaml
    runtimeClass:
      name: runc
      create: false
    ```
  </Step>

  <Step title="Install or update the sandbox chart">
    On an existing Amazon EKS install, this step removes the `gvisor` class, so wait until you’re finished with the sessions that use it. Run this command from the top directory of the archive for your server’s release. For a first install, replace `upgrade` with `install`.

    ```bash
    helm upgrade cma kubernetes/chart --namespace cma -f cma-values.yaml --wait
    ```
  </Step>
</Steps>

## Check the result

[Run a session](https://platform.claude.com/docs/en/managed-agents/self-hosted/kubernetes#run-a-session) so that a sandbox starts. Then, list the RuntimeClass and the sandbox pods:

```bash
kubectl get runtimeclass runc
kubectl -n cma get pods -l anthropic.com/role=sandbox \
  -o custom-columns=NAME:.metadata.name,RUNTIME:.spec.runtimeClassName,NODE:.spec.nodeName
```

The first command shows `runc` as the handler. The second shows the session’s pod with `runc` under `RUNTIME` and one of your sandbox nodes under `NODE`.

## Archive sessions after you move off `runc`

After you move to gVisor or Kata, earlier sessions still run under `runc`. To end them, copy out any files that you need and archive the sessions, which [deletes their `/workspace` volumes](https://platform.claude.com/docs/en/managed-agents/self-hosted/kubernetes#free-a-sessions-volume).

## Next steps

<CardGroup cols={2}>
  <Card title="Deploy on Kubernetes" icon="cube" href="https://platform.claude.com/docs/en/managed-agents/self-hosted/kubernetes#put-tls-in-front-of-the-server">
    Put TLS in front of the server and limit what sandboxes can reach.
  </Card>
</CardGroup>