---
title: Sandbox files and time limit in self-hosted Claude Managed Agents
url: https://platform.claude.com/docs/en/managed-agents/self-hosted/sandbox-files
description: Move files in and out of a session, see how long they last, and prepare for the 1-hour limit on a sandbox.
---

<Note>
  To request access to self-hosted Claude Managed Agents, contact your Anthropic account team. If you belong to a Claude Console organization that already has access, [sign in to the Claude Console](https://platform.claude.com) and switch to that organization. Then reload this page.
</Note>

An agent keeps its files in its sandbox’s working directory. On Kubernetes and Docker Compose, that directory is `/workspace`.

## Moving data in and out

No API serves the working directory, so how you move files depends on what runs your sandboxes.

| Sandboxes | Files in | Files out |
| ----- | ----- | ----- |
| Kubernetes or Docker Compose | Attach [Git repositories](https://platform.claude.com/docs/en/managed-agents/self-hosted/git-repositories) to the session. | Have the agent upload the files or run `git push`. |
| A worker that you start | Put files in the working directory before you send the message. | Read them from that directory afterward. |
| A container that you start for each session | [Stage the session’s files](https://platform.claude.com/docs/en/managed-agents/self-hosted-sandboxes-per-session#stage-files-for-a-session) in a directory and mount it as the working directory. | Collect them after the container exits. |

On Kubernetes and Docker Compose, you can also [use the Files API](https://platform.claude.com/docs/en/managed-agents/self-hosted/files#what-works) to attach files to a session and download its outputs.

## How long files last

On Kubernetes and Docker Compose, each session has its own `/workspace` volume. A sandbox stops when its session is idle, and the next sandbox finds the same files.

<Tabs>
  <Tab title="Docker Compose">
    The stack removes a volume, with every file in it, in these cases:

    | Session | Volume removed |
    | ----- | ----- |
    | Archived | Within about 1 hour |
    | Deleted | Within about 2 hours |
    | Idle with no tool call waiting | 7 days after its last turn |
    | Ended by a failure, even if you archive it | 7 days after its last turn |

    A session that’s [waiting for your client or a worker](https://platform.claude.com/docs/en/managed-agents/self-hosted/call-the-api#send-a-message-and-read-the-reply) to answer a tool call keeps its volume for as long as it waits.

    A session that continues without its volume gets new clones of its repositories and none of its other files.

    Two variables in `.env` control idle time:

    * **`CMA_SANDBOX_WORKSPACE_KEEP`:** Sets how long an idle session keeps its volume. Use days or hours, such as `30d` or `12h`.
    * **`CMA_SANDBOX_MAX_IDLE`:** Sets how long a sandbox keeps running after a turn. The default is 1 minute.
  </Tab>

  <Tab title="Kubernetes">
    A volume stays until its session ends or passes an idle limit that you set. To remove one or set that limit, follow [Free a session’s volume](https://platform.claude.com/docs/en/managed-agents/self-hosted/kubernetes#free-a-sessions-volume).
  </Tab>
</Tabs>

Deleting a session loses any [changes to memory stores](https://platform.claude.com/docs/en/managed-agents/self-hosted-sandboxes-memory#how-the-worker-handles-memory) that its sandbox hasn’t saved. [Archiving the session first](https://platform.claude.com/docs/en/managed-agents/self-hosted/troubleshooting#archive-before-deleting) gives the sandbox time to save them.

## Disk space on Docker Compose

Session volumes share the database’s disk and have no size limit, so they can fill it and stop the database. Watch that disk and [free space when it runs low](https://platform.claude.com/docs/en/managed-agents/self-hosted/troubleshooting#low-disk-space). The `docker system df -v` command shows each volume’s size.

<Warning>
  Never run `docker volume prune --all` on the Docker host. It deletes the files of live sessions that are between turns.
</Warning>

## The 1-hour limit

On Kubernetes and Docker Compose, a sandbox stops after about 1 hour, even in the middle of a turn. No setting changes this limit. The turn continues in a new sandbox, and your client gets no event for the switch.

The new sandbox usually starts within about 2 minutes on Docker Compose and 6 minutes on Kubernetes. Only some of the agent’s work carries over:

| Work | In the new sandbox |
| ----- | ----- |
| Files in `/workspace` | Kept, including any that the interrupted tool call left |
| Files in `/tmp` | Lost |
| Unsaved changes to memory stores | Lost |
| Background commands | Not restarted |
| The interrupted tool call | Runs again from the start, or returns an error if your client approved it |

In a long turn, have the agent upload or push its work as it goes. Avoid commands that cause harm if they run twice.