---
title: Set up Keycloak for workload authorization grants
url: https://platform.claude.com/docs/en/managed-agents/self-hosted/accept-workload-authorization-grants-keycloak
description: Set up a Keycloak realm as the authorization server for the grants that a self-hosted Claude Managed Agents deployment signs.
---

[Keycloak](https://www.keycloak.org) is an open-source identity and access management server that you can run as an authorization server. It can [accept workload authorization grants](https://platform.claude.com/docs/en/managed-agents/self-hosted/accept-workload-authorization-grants) from a [self-hosted Claude Managed Agents](https://platform.claude.com/docs/en/managed-agents/self-hosted) deployment, but it doesn’t check `typ`, `agent_id`, or `resource`. These steps make up for those checks, so skip none.

As a Keycloak administrator, set up the realm once, and then add its scopes and agents. Repeat those steps for each new scope or agent. Keep each default that the steps on this page don’t change.

## Before you begin

Make sure that you have the following:

* Keycloak at an `https` URL with no redirect
* Clocks on Keycloak and the deployment’s servers that differ by less than 30 seconds
* The deployment’s issuer URL and key set file
* The MCP server’s exact URL and scope names

## Set up the realm

Do these steps once for each MCP server. Another MCP server or deployment needs its own realm.

<Warning>
  In a shared realm, one MCP server can get a token that another accepts.
</Warning>

<Steps>
  <Step title="Create the realm">
    In place of the `resource` check, create a realm for only one deployment’s agents and one MCP server with one tenant.
  </Step>

  <Step title="Add the identity provider">
    Add the deployment as a **JWT Authorization Grant** identity provider, with its issuer URL. Turn off **Use JWKS URL**, and paste the key set into **Validating public key**.
  </Step>

  <Step title="Add the deployment’s client">
    Add a client whose ID isn’t the deployment’s issuer URL, with **Client authentication** on and **JWT Authorization Grant** as its only flow. Allow the provider that you added, and change these tabs:

    * **Credentials:** Select **Signed JWT**.
    * **Keys:** Import the key set as a **JSON Web Key Set**.
    * **Client scopes:** Remove all but `basic`. The list’s second page has two more to remove, `roles` and `web-origins`. In the dedicated scope, turn off **Full scope allowed**.
    * **Advanced:** Add a **Custom audience mapping** from the provider to the realm’s issuer URL, such as `https://keycloak.example.com/realms/tickets`.
  </Step>

  <Step title="Require the platform claim">
    In place of the `typ` check, require the claim `platform`, which only grants carry. Add a client profile whose `jwt-claim-enforcer` executor limits it to `managed_agents`. Apply the profile with a client policy whose `identity-provider-alias` condition lists the provider.
  </Step>

  <Step title="Add an introspection client, if you need one">
    If the MCP server introspects tokens, add a second client with **Client authentication** on and **Standard Token Exchange** off.
  </Step>

  <Step title="Brief the deployment’s operator">
    Follow step 7 of [Trust the deployment](https://platform.claude.com/docs/en/managed-agents/self-hosted/accept-workload-authorization-grants#trust-the-deployment). Have the operator list only this MCP server’s full URL for the realm, with no other server under its path.
  </Step>

  <Step title="Have the owner set up the MCP server">
    Have the MCP server’s owner follow [Set up the MCP server](https://platform.claude.com/docs/en/managed-agents/self-hosted/accept-workload-authorization-grants#set-up-the-mcp-server). An agent that lacks a role still gets a token, which only the audience and scope checks stop.
  </Step>
</Steps>

## Add a scope

Do these steps for each of the MCP server’s scopes, and again for each new scope.

<Steps>
  <Step title="Add a role">
    Add a realm role that holds no other role. Keep it out of the default roles and out of every group.
  </Step>

  <Step title="Add a client scope">
    Add a client scope with the scope’s name, and change these tabs:

    * **Settings:** Turn on **Include in token scope**.
    * **Mappers:** Add an **Audience** mapper with the MCP server’s URL in **Included Custom Audience**. If you have an introspection client, add a second **Audience** mapper with that client in **Included Client Audience**.
    * **Scope:** Assign the role. A scope with no role goes to every agent.
  </Step>

  <Step title="Add the scope to the deployment’s client">
    Add the client scope to the deployment’s client as optional.
  </Step>

  <Step title="Give a new scope to its agents">
    Skip this step during the first setup. For each scope that you add later, assign the role to any users that its agents already have. Then, run the [role removal test](https://platform.claude.com/docs/en/managed-agents/self-hosted/accept-workload-authorization-grants-keycloak#check-the-result).
  </Step>
</Steps>

## Add an agent

In place of the `agent_id` check, each agent and subagent has its own user. Do these steps for each existing one, with its ID and scopes from the operator. After the operator has [set up their server](https://platform.claude.com/docs/en/managed-agents/self-hosted/workload-authorization-grants#set-up-your-server), repeat them for each new one. Until then, the deployment can refuse to save an agent that names the MCP server.

<Steps>
  <Step title="Add a user">
    Add a user with no group.
  </Step>

  <Step title="Assign its roles">
    On the **Role mapping** tab, assign only the roles of that agent’s scopes. The `default-roles-` role that Keycloak adds can stay.
  </Step>

  <Step title="Link the user to the agent">
    On the **Identity provider links** tab, link the provider, with the agent ID as **Username** and the grant’s `sub` as **User ID**. The `sub` is the deployment’s issuer URL with `wimse` in place of `https`, then `/issuers/default/agent/` and the agent ID. If the operator gives you a tenant ID for the agent, use it in place of `default`.
  </Step>
</Steps>

## Check the result

Before use, run the [tests for accepting grants](https://platform.claude.com/docs/en/managed-agents/self-hosted/accept-workload-authorization-grants#check-the-result), the operator’s too. In the operator’s scope test, the added scope is `roles`, and it must get `invalid_scope`. The URL change in the table covers the test with another audience.

Whoever can start a test agent’s sessions has every scope, so delete its user after any testing. To add it, follow [Add an agent](https://platform.claude.com/docs/en/managed-agents/self-hosted/accept-workload-authorization-grants-keycloak#add-an-agent) with the role of every scope.

For each row, make the change, have that agent call a tool, and undo the change. After each undo, the same call must work. Each call needs a new session and a vault credential with every scope.

| Change | The session’s deployment log must have |
| ----- | ----- |
| For each role, remove only it from the user, and call a tool that needs it | `did not accept` |
| Change the MCP server’s URL in every scope’s mapper | `did not accept` |
| Change the **Custom audience mapping** value | An `answer` of `invalid_grant` |
| Replace the executor’s claim name with one that grants lack, such as `platform_test` | An `answer` of `invalid_request` |

If a call that must work gets an `answer` of `invalid_client` or `invalid_grant`, the clocks can be the cause. If a test fails, fix that check and repeat every test. Repeat them after any upgrade too, while no agent works, because every change but the role removal can stop any agent.

## Handle other changes

Handle each change as follows:

* **A change to roles:** Repeat the role removal test.
* **A new key set:** At once, replace the set in the provider and the deployment’s client. Then, click **Save** on that client’s **Settings** tab, or a removed key can keep working.
* **A new `sub` or `platform`:** Grants fail until you update the links or profile, so have the operator tell you [before an upgrade](https://platform.claude.com/docs/en/managed-agents/self-hosted/workload-authorization-grants#if-you-upgrade).
* **An agent must stop:** Disable each user that the operator names. An issued token can work for 5 more minutes, unless the MCP server introspects it each time.