---
title: Stop a sandbox on your server
url: https://platform.claude.com/docs/en/managed-agents/self-hosted/stop-a-sandbox
description: Learn how to stop a sandbox by hand on a self-hosted Claude Managed Agents server when a pause doesn't stop it.
---

<Note>
  To request access to self-hosted Claude Managed Agents, contact your Anthropic account team. If you belong to a Claude Console organization that already has access, [sign in to the Claude Console](https://platform.claude.com) and switch to that organization. Then reload this page.
</Note>

Compromised code can freeze its worker and keep running with the sandbox’s network access. Stop a sandbox yourself if you suspect that it’s compromised or if its session is still `pausing` after a minute.

## Before you begin

You need an administrator’s credential and a terminal, set up as for [pausing an agent](https://platform.claude.com/docs/en/managed-agents/self-hosted/pause-an-agent#before-you-begin).

## Stop a sandbox

First, [pause the session’s own agent](https://platform.claude.com/docs/en/managed-agents/self-hosted/pause-an-agent#pause-the-agent), which can be a coordinator. Otherwise, a new sandbox can repeat the tool call. If the session has ended, stopping its sandbox can delete its files, so decide whether to [copy the session’s files](https://platform.claude.com/docs/en/managed-agents/self-hosted/pause-an-agent#files-in-workspace) first. Its code runs while you copy. These steps lose memory edits that the worker hasn’t uploaded.

<Steps>
  <Step title="Stop the sandbox">
    Stop the sandbox with your session’s ID in the command. If nothing matches, check the ID and the Docker host or namespace. On Kubernetes, also [stop a `Terminating` pod](https://platform.claude.com/docs/en/managed-agents/self-hosted/stop-a-sandbox#stop-a-terminating-pod) of the session.

    <Tabs>
      <Tab title="Docker Compose">
        ```bash
        docker kill $(docker ps -q \
          --filter label=cma-server.session=sesn_local_011CZkZAtmR3yMPDzynEDxu7)
        ```
      </Tab>

      <Tab title="GKE">
        Delete only the pod, because the `/workspace` volume goes with the `sandbox` object. The second command finds the pod’s name where it differs from the sandbox’s:

        ```bash
        SANDBOX=$(kubectl -n cma get sandboxes \
          -l anthropic.com/session-id=sesn_local_011CZkZAtmR3yMPDzynEDxu7 \
          -o jsonpath='{.items[*].metadata.name}')
        POD=$(kubectl -n cma get sandbox "${SANDBOX:?}" \
          -o jsonpath='{.metadata.annotations.agents\.x-k8s\.io/pod-name}')
        kubectl -n cma delete pod "${POD:-${SANDBOX:?}}" --grace-period=1
        ```
      </Tab>

      <Tab title="Other Kubernetes">
        Delete only the pod, because the `/workspace` volume goes with the `sandboxclaim` and `sandbox` objects. The second command finds the pod’s name where it differs from the sandbox’s:

        ```bash
        SANDBOX=$(kubectl -n cma get sandboxclaims \
          -l anthropic.com/session-id=sesn_local_011CZkZAtmR3yMPDzynEDxu7 \
          -o jsonpath='{.items[*].status.sandbox.name}')
        POD=$(kubectl -n cma get sandbox "${SANDBOX:?}" \
          -o jsonpath='{.metadata.annotations.agents\.x-k8s\.io/pod-name}')
        kubectl -n cma delete pod "${POD:-${SANDBOX:?}}" --grace-period=1
        ```
      </Tab>

      <Tab title="Your workers">
        Stop the container or VM that runs the session’s tools.
      </Tab>
    </Tabs>

    On Kubernetes, a replacement pod can start. `kubectl` prints `deleted` before the pod has stopped, so the old pod can run until the command returns. Don’t add `--force`, which hides the pod and doesn’t stop it. If the command hangs after it prints `deleted`, press Ctrl+C, which leaves the delete in effect. Then, start at step 3 of [Stop a `Terminating` pod](https://platform.claude.com/docs/en/managed-agents/self-hosted/stop-a-sandbox#stop-a-terminating-pod), with `${POD:-$SANDBOX}` as the pod’s name.
  </Step>

  <Step title="Force-stop the work item">
    As an administrator, force-stop the session’s work item, its entry in the environment’s queue. This ends the worker’s token for the session. A deleted session gets a `404` error. Use the IDs of the session and its environment, and check that the work item is `stopped`:

    <CodeGroup>
      <CodeGroupItem>
        With a token, change the header as [Pause the agent](https://platform.claude.com/docs/en/managed-agents/self-hosted/pause-an-agent#pause-the-agent) says:

        ```bash cURL
        curl "$ANTHROPIC_BASE_URL/v1/environments/env_local_01595EKxaaTTGwwY3kyXdtbs/work/sesn_local_011CZkZAtmR3yMPDzynEDxu7/stop" \
          -sS \
          --fail-with-body \
          -H "x-api-key: $ANTHROPIC_API_KEY" \
          -H "anthropic-version: 2026-10-21" \
          -H "anthropic-beta: managed-agents-2026-04-01" \
          -H "content-type: application/json" \
          -d '{"force": true}'
        ```
      </CodeGroupItem>

      ```bash CLI
      ant beta:environments:work stop \
        --environment-id env_local_01595EKxaaTTGwwY3kyXdtbs \
        --work-id sesn_local_011CZkZAtmR3yMPDzynEDxu7 \
        --force
      ```

      ```python Python
      client = Anthropic()

      work = client.beta.environments.work.stop(
          "sesn_local_011CZkZAtmR3yMPDzynEDxu7",
          environment_id="env_local_01595EKxaaTTGwwY3kyXdtbs",
          force=True,
      )
      print(work.state)
      ```

      ```typescript TypeScript
      const client = new Anthropic();

      const work = await client.beta.environments.work.stop("sesn_local_011CZkZAtmR3yMPDzynEDxu7", {
        environment_id: "env_local_01595EKxaaTTGwwY3kyXdtbs",
        force: true
      });
      console.log(work.state);
      ```

      ```csharp C#
      AnthropicClient client = new();

      var work = await client.Beta.Environments.Work.Stop(
          "sesn_local_011CZkZAtmR3yMPDzynEDxu7",
          new() { EnvironmentID = "env_local_01595EKxaaTTGwwY3kyXdtbs", Force = true }
      );
      Console.WriteLine(work.State);
      ```

      ```go Go
      client := anthropic.NewClient()

      work, err := client.Beta.Environments.Work.Stop(
      	context.Background(),
      	"sesn_local_011CZkZAtmR3yMPDzynEDxu7",
      	anthropic.BetaEnvironmentWorkStopParams{
      		EnvironmentID: "env_local_01595EKxaaTTGwwY3kyXdtbs",
      		BetaSelfHostedWorkStopRequest: anthropic.BetaSelfHostedWorkStopRequestParam{
      			Force: anthropic.Bool(true),
      		},
      	},
      )
      if err != nil {
      	panic(err)
      }
      fmt.Println(work.State)
      ```

      ```java Java
      import com.anthropic.models.beta.environments.work.BetaSelfHostedWorkStopRequest;
      import com.anthropic.models.beta.environments.work.WorkStopParams;

      void main() {
          AnthropicClient client = AnthropicOkHttpClient.fromEnv();

          var work = client.beta().environments().work().stop(
              WorkStopParams.builder()
                  .environmentId("env_local_01595EKxaaTTGwwY3kyXdtbs")
                  .workId("sesn_local_011CZkZAtmR3yMPDzynEDxu7")
                  .betaSelfHostedWorkStopRequest(
                      BetaSelfHostedWorkStopRequest.builder().force(true).build()
                  )
                  .build()
          );
          IO.println(work.state());
      }
      ```

      ```php PHP
      $client = new Client();

      $work = $client->beta->environments->work->stop(
          'sesn_local_011CZkZAtmR3yMPDzynEDxu7',
          environmentID: 'env_local_01595EKxaaTTGwwY3kyXdtbs',
          force: true,
      );
      echo $work->state . "\n";
      ```

      ```ruby Ruby
      client = Anthropic::Client.new

      work = client.beta.environments.work.stop(
        "sesn_local_011CZkZAtmR3yMPDzynEDxu7",
        environment_id: "env_local_01595EKxaaTTGwwY3kyXdtbs",
        force: true
      )
      puts work.state
      ```

      ```rust Rust
      let client = Client::from_env()?;

      let params = WorkStopParams::builder()
          .environment_id("env_local_01595EKxaaTTGwwY3kyXdtbs")
          .work_id("sesn_local_011CZkZAtmR3yMPDzynEDxu7")
          .force(true)
          .build();
      let work = client.beta().environments().work().stop(params).await?;
      println!("{}", work.state);
      ```
    </CodeGroup>
  </Step>

  <Step title="Revoke and replace credentials">
    Revoke and replace each credential that the sandbox could read, such as the environment key of a worker that polls for work. Code that has the server API key can unpause agents. A restart erases a server that has no database. However, event streams that a leaked key or worker token opened can stay open until you restart the servers. A stream that a single sign-on token opened ends a minute after the token expires.
  </Step>
</Steps>

## Stop a `Terminating` pod

Minutes after a session ends, the dispatcher, which starts sandboxes on Kubernetes, deletes the session’s sandbox, so step 1 of [Stop a sandbox](https://platform.claude.com/docs/en/managed-agents/self-hosted/stop-a-sandbox#stop-a-sandbox) finds nothing. While the pod shows `Terminating`, its code can keep running for up to 6 minutes on a `Ready` node. Another delete doesn’t always end it sooner, and `--force` only hides it.

`/workspace` can go with the pod, so decide whether to [copy the session’s files](https://platform.claude.com/docs/en/managed-agents/self-hosted/pause-an-agent#files-in-workspace) first.

<Steps>
  <Step title="List the pods">
    List the sandbox pods and their nodes:

    ```bash
    kubectl -n cma get pods -l anthropic.com/role=sandbox -o wide
    ```
  </Step>

  <Step title="Find the session of each pod">
    Print the session ID of each `Terminating` pod, with the pod’s name in the command. If nothing prints, add `--previous` after `fetch`. Treat a pod that still shows no ID as your session’s:

    ```bash
    kubectl -n cma logs cma-sandbox-x7k2p -c fetch \
      | grep "assigned session"
    ```
  </Step>

  <Step title="End the processes">
    End the processes in each pod of your session. In another session’s pod, this command ends that session’s work:

    ```bash
    kubectl -n cma exec cma-sandbox-x7k2p -c worker -- \
      /bin/sh -c 'kill -KILL -1'
    ```
  </Step>

  <Step title="Check the pod">
    Repeat step 1 to check that the pod no longer shows `Terminating`. A new pod can have the same name.
  </Step>

  <Step title="Force-stop the work item">
    Force-stop the work item, as in step 2 of [Stop a sandbox](https://platform.claude.com/docs/en/managed-agents/self-hosted/stop-a-sandbox#stop-a-sandbox).
  </Step>

  <Step title="Decide whether to power off the node">
    If the pod still shows `Terminating`, its code can still run, with no time limit if its node isn’t `Ready`. Powering off the node’s machine stops it, but also ends the node’s other pods. Their commands can run again, and all the node’s sessions wait until it’s repaired or deleted. If you can’t wait, power off the machine, and delete the node only after that.
  </Step>

  <Step title="Revoke and replace credentials">
    Revoke and replace credentials, as in step 3 of [Stop a sandbox](https://platform.claude.com/docs/en/managed-agents/self-hosted/stop-a-sandbox#stop-a-sandbox).
  </Step>
</Steps>

After step 7, skip steps 2 and 3 of [Stop a sandbox](https://platform.claude.com/docs/en/managed-agents/self-hosted/stop-a-sandbox#stop-a-sandbox).