---
title: Use the console on your server
url: https://platform.claude.com/docs/en/managed-agents/self-hosted/console
description: Set up sign-in for the console on your self-hosted Claude Managed Agents server, then create agents and run sessions in a browser.
---

<Note>
  To request access to self-hosted Claude Managed Agents, contact your Anthropic account team. If you belong to a Claude Console organization that already has access, [sign in to the Claude Console](https://platform.claude.com) and switch to that organization. Then reload this page.
</Note>

The console on your server is a webpage that a self-hosted Claude Managed Agents server serves at the same address as its API. In it, you create agents, run sessions, and manage environments, credential vaults, memory stores, and skills, with no SDK or CLI.

It isn’t the Claude Console at platform.claude.com. It shows only what is on your server.

## Set up sign-in

An administrator sets up sign-in once. To try the console on one machine instead, follow [Try the console on your server](https://platform.claude.com/docs/en/managed-agents/self-hosted/quickstart#try-the-console-on-your-server), which uses the release’s mock sign-in provider.

<Steps>
  <Step title="Set up single sign-on and the terminal login">
    Follow [Single sign-on](https://platform.claude.com/docs/en/managed-agents/self-hosted/configure#single-sign-on), including [Let developers log in from a terminal](https://platform.claude.com/docs/en/managed-agents/self-hosted/configure#let-developers-log-in-from-a-terminal). The console signs people in through the application that you registered for the terminal login. It checks each token against the first entry of `audiences` in the issuer entry, so list that application’s audience first.
  </Step>

  <Step title="Serve the console over HTTPS">
    Put a proxy that terminates TLS in front of port 8400. [Put TLS in front of the server](https://platform.claude.com/docs/en/managed-agents/self-hosted/kubernetes#put-tls-in-front-of-the-server) lists what the proxy must do. Over plain HTTP, sign-in works only at `localhost` or `127.0.0.1`.
  </Step>

  <Step title="Add the console’s address to the application">
    In your identity provider, add your server’s HTTPS address as a second redirect URI of that application, with a trailing slash: `https://cma.example.com/`. Also allow its origin, `https://cma.example.com`, for cross-origin (CORS) requests.
  </Step>
</Steps>

To check the setup, [open the console](https://platform.claude.com/docs/en/managed-agents/self-hosted/console#open-the-console) and sign in.

## Open the console

If your applications call `https://cma.example.com`, open `https://cma.example.com/` in a browser, and click **Continue with SSO**.

You sign in through your identity provider. The console doesn’t accept the server API key. If the console says that logging in isn’t set up on this server, an administrator needs to [set up sign-in](https://platform.claude.com/docs/en/managed-agents/self-hosted/console#set-up-sign-in).

## Run an agent from the console

A blank agent’s built-in tools, such as `bash`, run on a worker, so select an environment that a worker is polling. [What runs where](https://platform.claude.com/docs/en/managed-agents/self-hosted#what-runs-where) says what a worker is. With no worker, the first tool call waits until one runs it. Administrators create environments, and they can see an environment’s workers on its **Workers** tab.

<Steps>
  <Step title="Create an agent">
    In the sidebar, select **Agents**, and click **Create agent**. Select a starting point, such as **Blank agent**, and enter a name.

    Click **Create agent**. The agent’s page opens.
  </Step>

  <Step title="Start a session">
    On the agent’s page, click **Start session**. Select an environment, and click **Create session**. The session’s page opens.
  </Step>

  <Step title="Send a message">
    Enter a message in the box at the bottom of the page, and send it. The page updates as the agent works. If a tool call waits for you, its card shows **Approve** and **Deny**.
  </Step>
</Steps>

While a tool call waits for you, the session’s badge says **Idle**.

To open any other session, such as one that an application started through the API, select **Sessions** in the sidebar, and then select the session.

## Who sees what

Your role determines what the console shows, as it does in the API:

* **Administrators** see everything on the server.
* **People with the `developer` or `user` role** see every environment. Of the agents, sessions, vaults, memory stores, and skills, they see only what they created under their own sign-in.

An agent or session that was created with the server API key, such as the quickstart’s, appears only to administrators. For the full table, see [What each role can do](https://platform.claude.com/docs/en/managed-agents/self-hosted/configure#what-each-role-can-do).

## Turn off the console

The server serves the console by default. To turn it off, add `serve: false` to the `console` section of the [settings file](https://platform.claude.com/docs/en/managed-agents/self-hosted/configuration-reference#where-settings-go), or add the section if the file has none:

```yaml
console:
  serve: false
```

Then, [restart your servers](https://platform.claude.com/docs/en/managed-agents/self-hosted/configuration-reference#apply-a-change-to-the-settings-file). The server stops serving the console, but agents and sessions keep working through the API.

## Next steps

* [Call the API on a self-hosted server](https://platform.claude.com/docs/en/managed-agents/self-hosted/call-the-api): Do the same work from your code or the `ant` CLI.
* [Data and access in self-hosted Claude Managed Agents](https://platform.claude.com/docs/en/managed-agents/self-hosted-data-and-access#who-can-reach-the-server): See who can reach the server and its console.