---
title: Workload authorization grants
url: https://platform.claude.com/docs/en/managed-agents/self-hosted/workload-authorization-grants
description: Have your self-hosted Claude Managed Agents server get an OAuth access token for each agent, so that agents can call MCP servers that an authorization server protects.
---

<Note>
  To request access to self-hosted Claude Managed Agents, contact your Anthropic account team. If you belong to a Claude Console organization that already has access, [sign in to the Claude Console](https://platform.claude.com) and switch to that organization. Then reload this page.
</Note>

Workload authorization grants (WAG) are part of [agent identity](https://platform.claude.com/docs/en/managed-agents/self-hosted/agent-identity#agent-identity) in self-hosted Claude Managed Agents. With grants, your server can get an OAuth access token for each agent, in place of a token that you supply. The server signs a grant, a short-lived JSON Web Token (JWT) that identifies the agent, not a user. The server then trades the grant at the authorization server that protects an MCP server. Grants are in beta.

## Before you begin

Make sure that you have the following:

* The [latest release](https://platform.claude.com/docs/en/managed-agents/self-hosted/upgrade) on every server
* An [issuer and signing key](https://platform.claude.com/docs/en/managed-agents/self-hosted/agent-identity#set-up-the-issuer) that no other deployment uses
* An [authorization server that fits](https://platform.claude.com/docs/en/managed-agents/self-hosted/accept-workload-authorization-grants#check-that-your-authorization-server-fits), or the open-source server [Keycloak with extra setup](https://platform.claude.com/docs/en/managed-agents/self-hosted/accept-workload-authorization-grants-keycloak)
* An MCP server that uses the streamable HTTP transport, at an `https` URL with no query or `%`
* An [API client that points at your server](https://platform.claude.com/docs/en/managed-agents/self-hosted/call-the-api#point-your-client-at-your-server)

## Whom you trust with an agent’s access

Before you set up grants, consider who can use an agent’s access:

* **The authorization server sets the limits.** By default, any caller with a [role on your server](https://platform.claude.com/docs/en/managed-agents/self-hosted/configure#what-each-role-can-do) can create agents and vaults, and so choose the scope. An authorization server rule that’s wider than one agent admits other agents. Whoever can start or message an agent’s sessions uses its access.
* **An MCP server can use or pass on each token that it receives.** It can write one into a tool result, which [joins the session history](https://platform.claude.com/docs/en/managed-agents/self-hosted-data-and-access#grants-and-access-tokens). List only MCP servers whose operator you trust.
* **Whoever holds the signing key can sign as any agent.** A leaked key works until every authorization server drops it.

## Set up your server

Do these steps as the server’s operator, once for each MCP server.

<Warning>
  Anyone who can save an agent or start a session can have your server send MCP requests to any path on allowed hosts and ports.
</Warning>

Never allow ports where a service trusts requests from your network. Before step 3, have both owners in step 1 confirm that no port needed for grants has such a service. If either can’t, these steps don’t cover your case, so stop. The `urls` setting doesn’t limit those requests. For other ways to protect that service, see the [documentation in your release’s archive](https://platform.claude.com/docs/en/managed-agents/self-hosted#where-to-start).

<Steps>
  <Step title="Have the other owners set up their servers">
    Have the owners of the authorization server and the MCP server follow [Accept workload authorization grants](https://platform.claude.com/docs/en/managed-agents/self-hosted/accept-workload-authorization-grants).
  </Step>

  <Step title="Check that these steps fit your server">
    List agents through the API. Go on only if a server’s `info`-level log has that call’s `/v1/agents` `request` line with status `200` and no `workspace` field. If the line is missing or has another status, fix the call or the log level, and try again. If it has the field, these steps can open other hosts, so stop. For that case, see the rules for `config.mcp.allowed_hostnames` in the [documentation in your release’s archive](https://platform.claude.com/docs/en/managed-agents/self-hosted#where-to-start).
  </Step>

  <Step title="Allow the hosts and list the authorization server">
    In the [settings file](https://platform.claude.com/docs/en/managed-agents/self-hosted/configuration-reference#where-settings-go), allow the host and port of the MCP server, the authorization server, and its token endpoint. Then, [list the authorization server](https://platform.claude.com/docs/en/managed-agents/self-hosted/configuration-reference#workload-authorization-grant-settings):

    ```yaml
    mcp:
      allowed_hostnames:
        # Keep your other entries here
        - mcp.example.com:443
        # The issuer URL and the token endpoint share this host
        - login.example.com:443
    agent_identity:
      # Keep your own issuer and signing key settings here
      wag:
        authorization_servers:
          - issuer: https://login.example.com
            # client_id: cma-deployment-1  # If it requires a client
            urls:
              # With Keycloak, list only one MCP server's full URL
              - https://mcp.example.com/tickets
    ```

    Keep each token endpoint out of `agent_identity.direct.audiences`, because an MCP server could offer an agent token there as a grant.
  </Step>

  <Step title="Check all host entries">
    Check each entry for these cases:

    * **No port:** It allows every port, so name each port in use instead.
    * **A new private host:** If you control its DNS records, list its name under [`mcp.private_hostnames`](https://platform.claude.com/docs/en/managed-agents/self-hosted/mcp-servers#private-addresses) too. Leave the port out.
    * **`CMA_MCP__ALLOWED_HOSTNAMES` is set, even empty:** It overrides the file, so [change the variable](https://platform.claude.com/docs/en/managed-agents/self-hosted/configuration-reference#pass-a-credential-to-the-compose-stack) too.
  </Step>

  <Step title="Restart your servers">
    [Restart your servers](https://platform.claude.com/docs/en/managed-agents/self-hosted/configuration-reference#apply-a-change-to-the-settings-file). Each must log your `mcp.allowed_hostnames` list, `workload authorization grants are signed`, and `cma-server listening`.
  </Step>
</Steps>

## Give an agent access

Do these steps as the agent’s developer, for each agent that calls the MCP server.

<Steps>
  <Step title="Declare the MCP server">
    [Declare the MCP server on the agent](https://platform.claude.com/docs/en/managed-agents/mcp-connector#declare-mcp-servers-on-the-agent), not the session, with its toolset, its exact URL, and no `auth` field.
  </Step>

  <Step title="Have the authorization server allow the agent">
    Have the authorization server allow the IDs of the agent and each [subagent that calls the MCP server](https://platform.claude.com/docs/en/managed-agents/multiagent-orchestration#connect-agents-to-mcp-servers), for this MCP server and scope.
  </Step>

  <Step title="Create a vault and add the credential">
    [Create a vault](https://platform.claude.com/docs/en/managed-agents/vaults#create-a-vault), and add a `wag` credential. Its scope is a space-separated list. Without it, the authorization server’s rules set the access. With Keycloak, always set it.

    <CodeGroup exclude="python, typescript, csharp, go, java, php, ruby">
      <CodeGroupItem>
        With [single sign-on](https://platform.claude.com/docs/en/managed-agents/self-hosted/configure#single-sign-on), replace the `x-api-key` header with `Authorization: Bearer <token>`.

        ```bash cURL
        curl -sS --fail-with-body "$ANTHROPIC_BASE_URL/v1/vaults/vlt_011CZkZDLs7fYzm3hXhGLUvx/credentials" \
          -H "x-api-key: $ANTHROPIC_API_KEY" \
          -H "anthropic-version: 2026-10-21" \
          -H "anthropic-beta: managed-agents-2026-04-01,self-hosted-2026-12-01" \
          -H "content-type: application/json" \
          -d '{
            "display_name": "Tickets",
            "auth": {
              "type": "wag",
              "mcp_server_url": "https://mcp.example.com/tickets",
              "scope": "tickets:read"
            }
          }'
        ```
      </CodeGroupItem>

      <CodeGroupItem>
        Pass `auth` in the `--auth` flag, because some `ant` releases drop `scope` from standard input with no error. The `--beta` flag replaces the default beta, so name both.

        ```bash CLI
        ant beta:vaults:credentials create \
          --vault-id vlt_011CZkZDLs7fYzm3hXhGLUvx \
          --display-name Tickets \
          --beta managed-agents-2026-04-01,self-hosted-2026-12-01 \
          --auth '{type: wag, mcp_server_url: "https://mcp.example.com/tickets", scope: "tickets:read"}'
        ```
      </CodeGroupItem>
    </CodeGroup>

    Only this request needs the `self-hosted-2026-12-01` beta.
  </Step>

  <Step title="Check the response">
    If the scope or tenant that you sent is missing or `null` in the response, delete the credential and add it as step 3 says.
  </Step>
</Steps>

## Check the result

Before agents rely on the grant, run these tests in order:

1. [Start a session with only this vault](https://platform.claude.com/docs/en/managed-agents/vaults#reference-the-vault-at-session-creation), ask for an MCP tool, and [confirm the tool call](https://platform.claude.com/docs/en/managed-agents/events-and-streaming#confirm-a-tool-call) if it waits. The [session’s events](https://platform.claude.com/docs/en/managed-agents/events-and-streaming#list-past-events) must have an `agent.mcp_tool_result` event with the tool’s answer.
2. Repeat with no vault. A `session.error` event must show `no credential is stored` for this MCP server’s entry.
3. Repeat with an agent that the authorization server doesn’t know, with the same entry and vault.
4. Repeat with the allowed agent and a test vault whose credential adds only an existing scope that the agent can’t have.
5. Find the session IDs of steps 3 and 4 in your servers’ logs. Each must show a `cause` of `grant_refused` and an `answer` of `invalid_grant` (step 3) or `invalid_scope` (step 4). Otherwise, step 4 passes only if the administrator confirms that they issued its token without that scope.

If a step fails, fix the cause, wait 5 minutes, and repeat every step in new sessions before agents rely on the grant. For other failures or private certificate authorities, see the [documentation in your release’s archive](https://platform.claude.com/docs/en/managed-agents/self-hosted#where-to-start).

The [validation endpoint for OAuth credentials](https://platform.claude.com/docs/en/api/beta/vaults/credentials/mcp_oauth_validate) can’t test a `wag` credential, so it returns a `400` error.

If the credential replaces another, revoke the earlier secret where it was issued once nothing uses it, and delete its credential. [Archiving can leave a secret stored](https://platform.claude.com/docs/en/managed-agents/self-hosted/differences#vault-credentials).

## Stop an agent’s access

<Warning>
  If you delete or archive the `wag` credential or its vault, running sessions call the MCP server with another credential or none.
</Warning>

Leave both in place. An issued token can work until it expires, even if it’s revoked. Your servers reuse a session’s token until it nears expiry, for an hour at most. Until then, that session can miss changes at the authorization server. These steps stop the agent, not its author, who can use other allowed agents:

1. Remove the MCP server’s entries and toolsets from the agent and from each subagent that any of its versions lists. New calls under the grant then fail. A call that’s already running can still finish.
2. Have the authorization server refuse the agent and those subagents, and revoke their tokens.
3. [Restart your servers](https://platform.claude.com/docs/en/managed-agents/self-hosted/configuration-reference#apply-a-change-to-the-settings-file). Until all have restarted, a held token works again if the entry comes back.
4. Revoke any other vault credential for that MCP server where it was issued.

## Special cases

### If the signing key leaks

To cut off a leaked key, follow these steps:

1. Right away, follow each leak rule under [Set up the issuer](https://platform.claude.com/docs/en/managed-agents/self-hosted/agent-identity#set-up-the-issuer). Receivers include authorization servers.
2. Have each authorization server revoke your agents’ tokens. Revoked tokens can work until expiry.

### If you upgrade

[Before you upgrade](https://platform.claude.com/docs/en/managed-agents/self-hosted/upgrade#before-you-upgrade), check the new release’s `CHANGELOG.md` for changes to grants. Tell each authorization server’s administrator about them.

### If you roll back an upgrade

Before you [roll back an upgrade](https://platform.claude.com/docs/en/managed-agents/self-hosted/roll-back), save the API’s record of each active `wag` credential. Use a caller that can read every vault, such as an `admin`. For the full steps, see the [documentation in the archive](https://platform.claude.com/docs/en/managed-agents/self-hosted#where-to-start) of the release that you’re leaving. A 0.17 or earlier release lacks grants and can’t start if `agent_identity.wag` is set. A release that lacks `client_id` under that setting can’t start if `client_id` is set.

<Warning>
  A restore can remove a `wag` credential. Sessions then call its MCP server with another credential or none.
</Warning>

In any case, keep to these rules:

* Leave each credential whose record you saved, and its vault, in place, even if an error says to delete the credential.
* For a 0.17 or earlier release, have clients stop sending the `self-hosted-2026-12-01` beta. That release refuses it on environment and skill requests.
* The old release’s files can bring back access that you removed and an earlier [signing key](https://platform.claude.com/docs/en/managed-agents/self-hosted/agent-identity#set-up-the-issuer). Repeat those changes in the files before you start the old release.
* Keep each authorization server’s issuer URL and token endpoint out of the old release’s `agent_identity.direct.audiences`. An MCP server could otherwise offer an agent token there as a grant.
* Keep the host of each `wag` credential and authorization server out of the old release’s `mcp` lists and `CMA_MCP__ALLOWED_HOSTNAMES`. If a server can’t start because another setting lists those hosts, remove them and any emptied entry there too.
* On a release with grants, set `agent_identity.wag`, and replace each missing or changed credential as in [Give an agent access](https://platform.claude.com/docs/en/managed-agents/self-hosted/workload-authorization-grants#give-an-agent-access). After a restore, also repeat each deletion that you made after the backup, and [stop an agent’s access](https://platform.claude.com/docs/en/managed-agents/self-hosted/workload-authorization-grants#stop-an-agents-access) again if you had stopped it. Only then, put back what the previous rule removed.
