---
title: Restore a database backup
url: https://platform.claude.com/docs/en/managed-agents/self-hosted/restore-a-backup
description: Replace the database of a self-hosted Claude Managed Agents deployment with a backup and start the release that the backup came from.
---

<Note>
  To request access to self-hosted Claude Managed Agents, contact your Anthropic account team. If you belong to a Claude Console organization that already has access, [sign in to the Claude Console](https://platform.claude.com) and switch to that organization. Then reload this page.
</Note>

## Who needs to restore a backup

Restore a backup when you [roll back an upgrade](https://platform.claude.com/docs/en/managed-agents/self-hosted/roll-back) of self-hosted Claude Managed Agents and the old release refuses the migrated database.

You can also restore without changing releases. In that case, “old” and “new” in these steps both mean the release that you run.

<Warning>
  A restore discards everything that clients have written since the backup started.
</Warning>

A restore affects your agents’ work in these ways:

* **Workspace files:** Sessions created since the backup lose their `/workspace` files unless you [copy the files](https://platform.claude.com/docs/en/managed-agents/self-hosted/restore-a-backup#copy-files).
* **Files API outputs:** Those written after the backup are lost, so [download the outputs that you need](https://platform.claude.com/docs/en/managed-agents/self-hosted/files#download-outputs) while the new release is still running.
* **Unfinished turns:** They run again, so their tool calls can repeat.

A restore also lifts later agent pauses, including those from risk detection. Unless you’re sure that no agent was paused and no sandbox was force-stopped since the backup, follow [Keep a pause through a database restore](https://platform.claude.com/docs/en/managed-agents/self-hosted/keep-a-pause-through-a-database-restore). That page sends you back here for the restore steps.

If you use workload authorization grants, a restore can remove their credentials. Read the [rollback rules for grants](https://platform.claude.com/docs/en/managed-agents/self-hosted/workload-authorization-grants#if-you-roll-back-an-upgrade) first.

## Before you begin

To restore a backup, you need the following:

* **The backup and its backup key:** You created both when you [backed up the database](https://platform.claude.com/docs/en/managed-agents/self-hosted/upgrade#back-up-the-database). In the commands, replace `cma_server-<old-version>.dump.age` and `cma-backup.agekey` with their paths.
* **`age`:** The commands that load the backup decrypt it with the [`age` encryption tool](https://age-encryption.org). Use version 1.4.0 or later.
* **The old release’s archive and settings:** If you haven’t already, [prepare the old release’s files](https://platform.claude.com/docs/en/managed-agents/self-hosted/roll-back#prepare-the-old-files) and [turn off idle cleanup](https://platform.claude.com/docs/en/managed-agents/self-hosted/roll-back#turn-off-idle-cleanup).
* **Disk space for two databases:** Your current database stays until you delete it.
* **A database administrator login, if you deploy on Kubernetes:** You use it to create, rename, and delete databases.

## Load the backup into a second database

Stop your clients and any workers that you started yourself. Then, load the backup into a database of its own so that a failed load can’t harm your current one.

Any PostgreSQL role can connect to a new database and read its live session text. If your current database restricts `CONNECT` or has default privileges, repeat those settings right after you create the second one.

<Tabs>
  <Tab title="Kubernetes">
    1. Find your connection string, which names `<database>` and `<role>`, in `migrate.database.url` in the server values file. If that isn’t set, use `database.url`. Leave out any password, because the command prompts for it. Point any certificate path at a copy on this machine.

    2. Connect to the `postgres` database as a database administrator and create the second database:

       ```sql
       CREATE DATABASE <database>_restored OWNER <role>;
       ```

    3. Load the backup with a `pg_restore` that has the same major version as your database server. In the connection string, change the database to `<database>_restored`.

       ```bash
       age -d -i cma-backup.agekey cma_server-<old-version>.dump.age \
         | PGSSLMODE=require pg_restore -d '<connection-string-for-restored-database>' --no-owner --exit-on-error
       ```

    If you get an error, fix its cause, run `DROP DATABASE <database>_restored;`, and repeat steps 2 and 3.
  </Tab>

  <Tab title="Docker Compose">
    Set up the terminal where you run Compose commands:

    * Run `unset ANTHROPIC_BASE_URL ANTHROPIC_API_KEY ANTHROPIC_AUTH_TOKEN`. Otherwise, Compose passes their values to your server, which uses them for model calls.
    * If your stack uses extra Compose files, list every file in `COMPOSE_FILE`, including `docker-compose.yml` and any `docker-compose.override.yml`. For example, run `export COMPOSE_FILE=docker-compose.yml:docker-compose.egress.yml`.
    * If your stack has a custom project name, export it as `COMPOSE_PROJECT_NAME`.

    Use this terminal for every `docker compose` command in the restore. To leave only the database running, follow these steps:

    1. Run `unset CMA_SANDBOX_WORKSPACE_KEEP`, because a value in your terminal can turn idle cleanup back on.
    2. Run `docker compose down` in the Compose directory where you last started the stack. After a failed redeploy, that’s the old one.
    3. Go to the old Compose directory and stay there for the rest of the restore.
    4. Start the database with `docker compose up -d --wait postgres`.

    Create the second database and load the backup into it. Leave `$POSTGRES_USER` and `$POSTGRES_DB` as they are, because the container sets them.

    ```bash
    docker compose exec -T postgres sh -c 'psql -U "$POSTGRES_USER" -d postgres \
        -c "DROP DATABASE IF EXISTS ${POSTGRES_DB}_restored" -c "CREATE DATABASE ${POSTGRES_DB}_restored"' \
      && age -d -i cma-backup.agekey cma_server-<old-version>.dump.age \
      | docker compose exec -T postgres sh -c 'pg_restore -U "$POSTGRES_USER" -d "${POSTGRES_DB}_restored" --no-owner --exit-on-error'
    ```

    A successful load prints `DROP DATABASE` and `CREATE DATABASE` with no error after them. If you get an error, fix its cause and run the command again.

    Until you swap the databases, you can return to the new release. Run `docker compose down` here and then `docker compose up --build -d` in the new Compose directory.
  </Tab>
</Tabs>

## Swap the databases

Give the restored database your current database’s name so that your connection settings keep working. The current database stays on disk with `_upgraded` added to its name.

<Tabs>
  <Tab title="Kubernetes">
    If a tool such as Argo CD manages your deployment, turn off its automated sync, or it can undo your changes and restart what you stop. Leave it off until everything runs again and the tool’s source matches what you deployed.

    Set `$server` to the name of your server’s Deployment:

    ```bash
    server=$(kubectl -n cma-server get deployment -l anthropic.com/role=server -o jsonpath='{.items[*].metadata.name}')
    echo "$server"
    ```

    If the output is empty, check that `kubectl` points to the right cluster.

    Stop everything before you swap, or sessions created since the backup can lose their files before you copy them:

    1. Stop the dispatcher, which manages sandboxes, and end the sandbox pods. For each environment, run these commands with its namespace after `-n`:

       ```bash
       kubectl -n cma scale deployment cma-dispatcher --replicas=0
       kubectl -n cma wait --for=delete pod -l anthropic.com/role=dispatcher \
         --field-selector=status.phase=Running --timeout=2m
       kubectl -n cma delete pod -l anthropic.com/role=sandbox
       ```

    2. Stop your servers:

       ```bash
       kubectl -n cma-server scale deployment/$server --replicas=0
       kubectl -n cma-server wait --for=delete pod -l anthropic.com/role=server --timeout=90s
       ```

    3. Connect to the `postgres` database as a database administrator and rename both databases:

       ```sql
       ALTER DATABASE <database> RENAME TO <database>_upgraded;
       ALTER DATABASE <database>_restored RENAME TO <database>;
       ```

       If a database is in use, close the connections that `pg_stat_activity` lists, such as a connection pooler’s. Then, rerun each statement that failed.

    4. Connect to `<database>` as `<role>` and run `ANALYZE;` to rebuild the statistics that PostgreSQL plans queries with. You can ignore warnings about system tables.
  </Tab>

  <Tab title="Docker Compose">
    1. Rename both databases:

       ```bash
       docker compose exec -T postgres sh -c 'psql -U "$POSTGRES_USER" -d postgres \
           -c "ALTER DATABASE $POSTGRES_DB RENAME TO ${POSTGRES_DB}_upgraded" \
           -c "ALTER DATABASE ${POSTGRES_DB}_restored RENAME TO $POSTGRES_DB"'
       ```

    2. Rebuild the statistics that PostgreSQL plans queries with:

       ```bash
       docker compose exec -T postgres sh -c 'psql -U "$POSTGRES_USER" -d "$POSTGRES_DB" -c ANALYZE'
       ```
  </Tab>
</Tabs>

## Revoke outdated credentials

The restored database holds the secrets that you had when you took the backup, and your server can use them as soon as it starts. If you’ve replaced or removed a vault credential since then, revoke the earlier one at the service that issued it.

The database also holds the key that signs workers’ tokens. If you’ve replaced that key since the backup, delete the restored one so that your server creates a new key when it starts:

<Tabs>
  <Tab title="Kubernetes">
    Connect to `<database>` as `<role>` and run this statement:

    ```sql
    DELETE FROM store_config WHERE key = 'worker_token_key';
    ```
  </Tab>

  <Tab title="Docker Compose">
    Run this command in the old Compose directory:

    ```bash
    echo "DELETE FROM store_config WHERE key = 'worker_token_key';" \
      | docker compose exec -T postgres sh -c 'psql -U "$POSTGRES_USER" -d "$POSTGRES_DB"'
    ```
  </Tab>
</Tabs>

## Stop schedules and workflows

A backup taken on 0.20.0 or later can hold work that restarts as soon as a server does. If your backup is from an earlier release, skip this step.

### Pause scheduled deployments

[Scheduled deployments](https://platform.claude.com/docs/en/managed-agents/self-hosted/scheduled-deployments) run on the schedules in the backup, even if someone archived, paused, or edited them later. To prevent that, pause them all:

<Tabs>
  <Tab title="Kubernetes">
    Connect to `<database>` as `<role>` and run this statement:

    ```sql
    UPDATE deployments SET paused = TRUE, next_run_at = NULL
      WHERE archived_at IS NULL AND NOT paused RETURNING id;
    ```
  </Tab>

  <Tab title="Docker Compose">
    Run this command in the old Compose directory:

    ```bash
    docker compose exec -T postgres sh -c 'psql -U "$POSTGRES_USER" -d "$POSTGRES_DB" \
        -c "UPDATE deployments SET paused = TRUE, next_run_at = NULL WHERE archived_at IS NULL AND NOT paused RETURNING id"'
    ```
  </Tab>
</Tabs>

Save the output, which lists the IDs that you paused.

### End workflow runs

Your server resumes every [dynamic workflow](https://platform.claude.com/docs/en/managed-agents/self-hosted/dynamic-workflows) run that was open when you took the backup, so a run can repeat its actions. End any run that must not continue. The [documentation in the new archive](https://platform.claude.com/docs/en/managed-agents/self-hosted#where-to-start) shows how to list and end runs with `cma-server sched` while no server is running.

## Start the old server

If you’ve rotated the encryption key since the backup, your server needs both keys in its Secret or `.env`. Set `CMA_STORE__CREDENTIALS_ENCRYPTION_KEY` to the newest key and `CMA_STORE__CREDENTIALS_ENCRYPTION_KEYS_RETIRING` to the key that your server had when you took the backup.

Start the server without its sandboxes so that you can correct the restored records first. If the old release is earlier than 0.16.0, use its [earlier service and command names](https://platform.claude.com/docs/en/managed-agents/self-hosted/upgrade/special-cases#object-names) from here on.

<Tabs>
  <Tab title="Kubernetes">
    If you use autoscaling, the usual `helm upgrade` doesn’t start stopped servers. To start them, follow the two steps in [Autoscaled servers](https://platform.claude.com/docs/en/managed-agents/self-hosted/upgrade/special-cases#autoscaling).

    From the old archive’s top directory, deploy only the server chart:

    ```bash
    helm upgrade cma-server kubernetes/server/chart --namespace cma-server -f cma-server-values.yaml --wait
    ```

    If the command fails although the servers are ready, [check the dispatcher’s environment key](https://platform.claude.com/docs/en/managed-agents/self-hosted/troubleshooting#if-the-key-check-fails), which might be newer than the backup.
  </Tab>

  <Tab title="Docker Compose">
    Start only the server’s service. If your stack uses `docker-compose.scale.yml`, add `lb` to the end of the command to start the load balancer too.

    ```bash
    docker compose up --build -d cma-server
    ```
  </Tab>
</Tabs>

## Redo later changes

Your agents, environments, vault credentials, and sessions are back as they were in the backup. So are the environment keys that workers authenticate with: keys that you revoked later work again, and keys that you created later are gone.

To bring them up to date, first connect to your server:

<Tabs>
  <Tab title="Kubernetes">
    Forward the server’s port and leave the command running:

    ```bash
    kubectl -n cma-server port-forward --address 127.0.0.1 svc/$server 8400:8400
    ```

    In a second terminal, [point your client at your server](https://platform.claude.com/docs/en/managed-agents/self-hosted/call-the-api#point-your-client-at-your-server). Use that terminal from here on.
  </Tab>

  <Tab title="Docker Compose">
    In a second terminal, [point your client at your server](https://platform.claude.com/docs/en/managed-agents/self-hosted/call-the-api#point-your-client-at-your-server). Don’t run `docker compose` there, because it would pass your client’s variables to the server.
  </Tab>
</Tabs>

Then, correct the records in the second terminal:

1. Repeat the changes that you made after the backup. For example, if you had archived an agent, archive it again.

2. From the old archive’s top directory, list the keys of every environment. Pass each ID from `ant beta:environments list` as `-env`:

   ```bash
   echo "$ANTHROPIC_API_KEY" | ./cma-server-admin list-keys \
     -base-url http://127.0.0.1:8400 -env env_01595EKxaaTTGwwY3kyXdtbs \
     -key-file - -all
   ```

3. Revoke each key that you had revoked. Pass its ID as `-key-id`:

   ```bash
   echo "$ANTHROPIC_API_KEY" | ./cma-server-admin revoke-key \
     -base-url http://127.0.0.1:8400 -env env_01595EKxaaTTGwwY3kyXdtbs \
     -key-id etok_01AbCdEfGhIjKlMnOpQrStUv -key-file -
   ```

4. If a key that you created for your own workers is missing, give them a new one:

   ```bash
   echo "$ANTHROPIC_API_KEY" | ./cma-server-admin mint-key \
     -base-url http://127.0.0.1:8400 -env env_01595EKxaaTTGwwY3kyXdtbs -key-file -
   ```

## Copy the files that you need

Save the `/workspace` files that you want to keep to a `.tar` file for each session. In a restore, the sessions at risk are those created since the backup. In a redeploy of 0.16.x or earlier, they’re all those that ran after the upgrade, whenever they were created.

<Tabs>
  <Tab title="Kubernetes">
    1. List each sandbox with its session and creation time. Use the environment’s namespace after `-n`. On Google Kubernetes Engine (GKE), write `sandboxes` in place of `sandboxclaims`.

       ```bash
       kubectl -n cma get sandboxclaims -o 'custom-columns=NAME:.metadata.name,SESSION:.metadata.labels.anthropic\.com/session-id,SANDBOX:.status.sandbox.name,CREATED:.metadata.creationTimestamp'
       ```

    2. Set `$SANDBOX` to the name in the `SANDBOX` column (`NAME` on GKE) and copy its files:

       ```bash
       SANDBOX=<sandbox-name>
       kubectl -n cma exec "$SANDBOX" -c worker -- tar -C /workspace -cf - . > "$SANDBOX.tar"
       ```

    3. If `kubectl` finds no pod, install `jq` and copy the files through a temporary pod:

       ```bash
       kubectl -n cma get sandbox "$SANDBOX" -o json | jq --arg volume "workspace-$SANDBOX" '{
         apiVersion: "v1", kind: "Pod", metadata: {name: ("copy-" + $volume)},
         spec: (.spec.podTemplate.spec | {
           runtimeClassName, nodeSelector, tolerations, imagePullSecrets, securityContext,
           automountServiceAccountToken: false, restartPolicy: "Never", terminationGracePeriodSeconds: 1,
           containers: [.containers[] | select(.name == "worker") | {
             name: "copy", image, resources, securityContext, command: ["sleep", "3600"],
             volumeMounts: [.volumeMounts[] | select(.mountPath == "/workspace") | .readOnly = true]}],
           volumes: [{name: "workspace", persistentVolumeClaim: {claimName: $volume, readOnly: true}}]})}' \
         | kubectl -n cma create -f - &&
         kubectl -n cma wait "pod/copy-workspace-$SANDBOX" --for=condition=Ready --timeout=5m &&
         kubectl -n cma exec "copy-workspace-$SANDBOX" -- tar -C /workspace -cf - . > "$SANDBOX.tar"
       kubectl -n cma delete pod "copy-workspace-$SANDBOX"
       ```
  </Tab>

  <Tab title="Docker Compose">
    1. List the sessions’ volumes. Each `/workspace` volume is named `<project>-ws-<session-id>`.

       ```bash
       docker volume ls --filter label=cma-server.workspace=true
       ```

       To see when a volume was created, run `docker volume inspect <name>`.

    2. Copy a session’s files. Take both values from its volume’s name:

       ```bash
       project=<project>
       session=<session-id>
       docker volume inspect "$project-ws-$session" >/dev/null &&
       docker run --rm --pull never --user 0 --entrypoint tar \
         --mount "type=volume,source=$project-ws-$session,target=/workspace,readonly" \
         "$project-sandbox" -C /workspace -cf - . > "workspace-$session.tar"
       ```
  </Tab>
</Tabs>

Check that `tar -tf` lists the files that you expect. An agent wrote them, so treat them as untrusted. Unpack them in an empty directory and don’t run `git` there, even through an editor or shell prompt.

If you’re redeploying, return to [Redeploy the old release](https://platform.claude.com/docs/en/managed-agents/self-hosted/roll-back#deploy-the-old-release-again).

## Start the sandboxes

<Warning>
  This step permanently deletes the `/workspace` files of sessions created since the backup, even with idle cleanup off.
</Warning>

Start any workers that you stopped. Then, start the sandboxes:

<Tabs>
  <Tab title="Kubernetes">
    From the old archive’s top directory, deploy the sandbox chart, which restarts the dispatcher. Run this command for each environment with its own Helm release name, namespace, and sandbox values file:

    ```bash
    helm upgrade cma kubernetes/chart --namespace cma -f cma-values.yaml --wait
    ```
  </Tab>

  <Tab title="Docker Compose">
    In your first terminal, start the rest of the stack:

    ```bash
    docker compose up --build -d
    ```
  </Tab>
</Tabs>

## Check the result and clean up

Test the deployment and return it to service:

1. [Start a session](https://platform.claude.com/docs/en/managed-agents/self-hosted/call-the-api#start-a-session) and ask the agent to run a command.
2. If the command runs, start your clients again. Otherwise, keep them stopped and [troubleshoot your deployment](https://platform.claude.com/docs/en/managed-agents/self-hosted/troubleshooting).
3. Check when it’s safe to [turn idle cleanup back on](https://platform.claude.com/docs/en/managed-agents/self-hosted/roll-back#turn-idle-cleanup-back-on).
4. If you paused scheduled deployments, ask their creators to unpause the ones that they still want.
5. If the restored deployment uses the Files API, list the files whose contents are gone. Run `cma-server files audit` as the [documentation in the new archive](https://platform.claude.com/docs/en/managed-agents/self-hosted#where-to-start) shows.

The `_upgraded` database still holds what clients wrote between the backup and the restore. Deleting it is permanent, so wait until you’re sure that you don’t need those records.

<Tabs>
  <Tab title="Kubernetes">
    To delete it, connect to the `postgres` database as a database administrator and run this statement:

    ```sql
    DROP DATABASE <database>_upgraded;
    ```
  </Tab>

  <Tab title="Docker Compose">
    To delete it, run this command in the old Compose directory:

    ```bash
    docker compose exec -T postgres sh -c 'psql -U "$POSTGRES_USER" -d postgres -c "DROP DATABASE ${POSTGRES_DB}_upgraded"'
    ```
  </Tab>
</Tabs>

## Test a backup

To check a backup before you depend on it, load it into a second database and then delete that database. Your deployment keeps running, and the backup passes if it loads with no error.

<Warning>
  Don’t start a server on the second database. It would run the backup’s unfinished turns again and call your inference provider and MCP servers. If you use the [Files API](https://platform.claude.com/docs/en/managed-agents/self-hosted/files), it could also delete your stored files.
</Warning>

In the commands, replace `cma_server-<old-version>.dump.age` and `cma-backup.agekey` with the paths of your backup and its backup key.

<Tabs>
  <Tab title="Kubernetes">
    1. Find your connection string, which names `<database>` and `<role>`, in `migrate.database.url` in the server values file. If that isn’t set, use `database.url`. Leave out any password, because the command prompts for it. Point any certificate path at a copy on this machine.

    2. Connect to the `postgres` database as a database administrator and create the second database:

       ```sql
       CREATE DATABASE <database>_restored OWNER <role>;
       ```

    3. Load the backup with a `pg_restore` that has the same major version as your database server. In the connection string, change the database to `<database>_restored`.

       ```bash
       age -d -i cma-backup.agekey cma_server-<old-version>.dump.age \
         | PGSSLMODE=require pg_restore -d '<connection-string-for-restored-database>' --no-owner --exit-on-error
       ```

    If you get an error, fix its cause, run `DROP DATABASE <database>_restored;`, and repeat steps 2 and 3.

    When you’re done, delete the second database as the database administrator:

    ```sql
    DROP DATABASE <database>_restored;
    ```
  </Tab>

  <Tab title="Docker Compose">
    Leave the stack running and go to its Compose directory.

    Create the second database and load the backup into it. Leave `$POSTGRES_USER` and `$POSTGRES_DB` as they are, because the container sets them.

    ```bash
    docker compose exec -T postgres sh -c 'psql -U "$POSTGRES_USER" -d postgres \
        -c "DROP DATABASE IF EXISTS ${POSTGRES_DB}_restored" -c "CREATE DATABASE ${POSTGRES_DB}_restored"' \
      && age -d -i cma-backup.agekey cma_server-<old-version>.dump.age \
      | docker compose exec -T postgres sh -c 'pg_restore -U "$POSTGRES_USER" -d "${POSTGRES_DB}_restored" --no-owner --exit-on-error'
    ```

    A successful load prints `DROP DATABASE` and `CREATE DATABASE` with no error after them. If you get an error, fix its cause and run the command again.

    When you’re done, delete the second database:

    ```bash
    docker compose exec -T postgres sh -c 'psql -U "$POSTGRES_USER" -d postgres -c "DROP DATABASE ${POSTGRES_DB}_restored"'
    ```
  </Tab>
</Tabs>

## Next steps

<CardGroup cols={2}>
  <Card title="Upgrade self-hosted Claude Managed Agents" icon="arrows-clockwise" href="https://platform.claude.com/docs/en/managed-agents/self-hosted/upgrade">
    Upgrade again after you’ve fixed the problem.
  </Card>
</CardGroup>