---
title: Roll back an upgrade
url: https://platform.claude.com/docs/en/managed-agents/self-hosted/roll-back
description: Return a self-hosted Claude Managed Agents deployment to the release that it ran before an upgrade, with or without restoring the database backup.
---

<Note>
  To request access to self-hosted Claude Managed Agents, contact your Anthropic account team. If you belong to a Claude Console organization that already has access, [sign in to the Claude Console](https://platform.claude.com) and switch to that organization. Then reload this page.
</Note>

## Who needs to roll back

Roll back when an upgrade of self-hosted Claude Managed Agents causes a problem that you can’t fix. You return from the new release to the old release, the one that you ran before. If the upgrade itself failed, [troubleshoot the upgrade](https://platform.claude.com/docs/en/managed-agents/self-hosted/troubleshooting#upgrades) first, because you might be able to finish it.

If you use workload authorization grants, read the [rollback rules for grants](https://platform.claude.com/docs/en/managed-agents/self-hosted/workload-authorization-grants#if-you-roll-back-an-upgrade) before you continue. A rollback can lose their credentials or bring back access that you removed.

## Choose how to roll back

You can’t reverse an upgrade’s migration, so how you roll back depends on whether the old release can run on the migrated database.

| Method | Use when | Effect on your database |
| ----- | ----- | ----- |
| **Redeploy** the old release | The old release accepts the migrated database. | You keep every record. |
| **Restore** your backup | The old release refuses the migrated database. | You lose everything written since the backup started. |

If you aren’t sure, try a redeploy. An old release that refuses the database leaves it unchanged, so you can still restore.

<Warning>
  If you redeploy 0.16.x or earlier, sessions that the new release served can [fail or end after the rollback](https://platform.claude.com/docs/en/managed-agents/self-hosted/troubleshooting#sessions-fail-after-rollback) and can lose their `/workspace` files.
</Warning>

If your sandboxes run on Google Kubernetes Engine (GKE), return to 0.16.x or earlier only if the cluster is still on GKE 1.35. That applies whichever method you use.

Releases 0.18.0 and earlier refuse the database after either of these events:

* An agent has started a [dynamic workflow](https://platform.claude.com/docs/en/managed-agents/self-hosted/dynamic-workflows) run, even one that failed. To prevent a first run, [set `workflows.enabled` to `false`](https://platform.claude.com/docs/en/managed-agents/self-hosted/dynamic-workflows#turn-off) now.
* All of your servers have had the `skills.store` setting at the same time, even if you removed it later.

Releases 0.17.0 and earlier can refuse the `self-hosted-2026-12-01` beta. If you return to one, remove that beta from your clients while they’re stopped.

Check the new archive’s `CHANGELOG.md` for extra work to go back from each release. Add that work to the next two steps, which both methods share.

## Prepare the old release’s files

If you’ve added settings since the upgrade, look up each one’s rollback steps in the [documentation in the new archive](https://platform.claude.com/docs/en/managed-agents/self-hosted#where-to-start). You have to undo some, such as TLS for the egress gateway, while the new release still runs. Record what you undo.

The old server can’t start with a setting from a later release, so go back to the files that it had before the upgrade:

<Tabs>
  <Tab title="Kubernetes">
    1. Save a copy of the new release’s values files, because repeating the upgrade overwrites them.
    2. Put the old server values file and each old sandbox values file in the top directory of the old release’s archive.
  </Tab>

  <Tab title="Docker Compose">
    1. Save a copy of `.env` and `compose.config.yaml` from the new Compose directory. Repeating the upgrade overwrites them, and they might hold your only copy of a secret.
    2. Open the same two files in the old Compose directory, where the stack ran before the upgrade.
  </Tab>
</Tabs>

The old files can give back access that you took away later, so repeat these changes in them:

* **Sign-in issuers:** Replace `auth.issuers` with its current value. Otherwise, one person might be able to pass as another.
* **Removed access:** Remove any access that the new files don’t allow, such as a group’s role or an allowed host.
* **Replaced credentials:** Update each credential that you replaced during or after the upgrade.
* **Egress gateway:** If you turned it on after the upgrade, turn it on here too. Otherwise, sandboxes get their earlier network access back.

A session that has outgrown the old release’s limits ends permanently at its next turn, so also carry over these limits:

* **Server memory:** Repeat any memory limit that your server has now. Set it in `server.resources.limits.memory` (Kubernetes) or on the server’s service in the old `docker-compose.yml` (Docker Compose).
* **Session size:** If you raised `limits.max_event_read_bytes` or `limits.max_model_request_bytes`, copy the value. Skip this for 0.16.x or earlier, which doesn’t start with either setting.

Releases 0.18.0 and earlier can also need changes outside those files:

* **Access limits:** They ignore an environment’s own list of hosts and any changes to what a role may do. Enforce those limits in your firewall or identity provider.
* **Your own authorization service:** They ask about a whole resource, such as a memory store, and never about its parts. If your rules deny only a part, deny the whole resource before you roll back.
* **PgBouncer:** They can stall behind PgBouncer 1.26 or later in transaction mode, so [leave transaction mode](https://platform.claude.com/docs/en/managed-agents/self-hosted/upgrade/special-cases#pgbouncer).

## Turn off idle cleanup

Idle cleanup deletes a session’s `/workspace` files after the session has been idle for a set time. On 0.17.x or earlier and after any restore, it can delete files that you still need.

Turn it off for every rollback, because a redeploy can end in a restore. Change both releases’ files so that it stays off whichever release you start.

<Tabs>
  <Tab title="Kubernetes">
    Write down any `dispatcher.retentionDays` value in the new sandbox values files. Then, change it to `0` in each old and new file that sets it.
  </Tab>

  <Tab title="Docker Compose">
    Write down any `CMA_SANDBOX_WORKSPACE_KEEP` value in the new `.env`. Then, set `CMA_SANDBOX_WORKSPACE_KEEP=0` in both `.env` files, which is safe on a release without idle cleanup. Add the line if it’s missing, because the default limit is 7 days.
  </Tab>
</Tabs>

**If you’re restoring, continue with [Restore a database backup](https://platform.claude.com/docs/en/managed-agents/self-hosted/restore-a-backup).** If you’re redeploying, go on to the next step.

## Stop using what the old release lacks

If you’ve used any of these features on 0.20.0, make the following changes while that release is still running:

* **Advisors:** Remove the [session advisor](https://platform.claude.com/docs/en/managed-agents/multiagent-orchestration#give-the-session-an-advisor) from each agent that has one. The old release can’t start sessions for those agents.
* **Long Claude Haiku 4.5 sessions:** Before you return to 0.16.x or earlier, finish any task that you need from these sessions. On those releases, one with more than 200,000 tokens of history ends permanently at its next turn.
* **The `multiagent_20261001` type:** Change the agent’s `multiagent` type to `coordinator`, or the old release refuses its sessions or drops its subagents. If the agent has no subagents, remove `multiagent` instead.
* **Async tools:** Let each session that uses async tools finish and then archive it. Its turns can fail on the old release.
* **Files API:** Stop giving agents work, let sessions finish, and [download the outputs](https://platform.claude.com/docs/en/managed-agents/self-hosted/files#download-outputs) that you need, because the old release can’t serve them. Then, have clients stop sending the `self-hosted-files-2026-12-09` beta, which the old release can refuse.

You can leave [scheduled deployments](https://platform.claude.com/docs/en/managed-agents/self-hosted/scheduled-deployments) as they are, but they don’t run until you upgrade again.

## Redeploy the old release

Plan for an outage. Stop your clients and let running sessions finish if they can. Then, stop any workers that you started yourself.

If the old release is 0.16.x or earlier, [copy the files that you need](https://platform.claude.com/docs/en/managed-agents/self-hosted/restore-a-backup#copy-files) now, because sessions can lose them when it starts. You can [recover the files only on Docker Compose](https://platform.claude.com/docs/en/managed-agents/self-hosted/roll-back#files-missing).

<Tabs>
  <Tab title="Kubernetes">
    First, set `server.resources.limits.memory` in the old server values file to the limit that you run now, which is `6Gi` unless you changed it. With the old chart’s 4 GiB limit, a session that has a thread larger than 512 MiB ends permanently.

    If a tool such as Argo CD manages your deployment, turn off its automated sync, or it can undo your changes and restart what you stop. Leave it off until everything runs again and the tool’s source matches what you deployed.

    Set `$server` to the name of your server’s Deployment:

    ```bash
    server=$(kubectl -n cma-server get deployment -l anthropic.com/role=server -o jsonpath='{.items[*].metadata.name}')
    echo "$server"
    ```

    If the output is empty, check that `kubectl` points to the right cluster.

    Then, replace the new release with the old one:

    1. Stop the dispatcher, which manages sandboxes, and end the sandbox pods. For each environment, run these commands with its namespace after `-n`:

       ```bash
       kubectl -n cma scale deployment cma-dispatcher --replicas=0
       kubectl -n cma wait --for=delete pod -l anthropic.com/role=dispatcher \
         --field-selector=status.phase=Running --timeout=2m
       kubectl -n cma delete pod -l anthropic.com/role=sandbox
       ```

    2. Stop your servers:

       ```bash
       kubectl -n cma-server scale deployment/$server --replicas=0
       kubectl -n cma-server wait --for=delete pod -l anthropic.com/role=server --timeout=90s
       ```

    3. In a second terminal, deploy the server chart from the old archive’s top directory.

       If you use autoscaling, the usual `helm upgrade` doesn’t start stopped servers. To start them, follow the two steps in [Autoscaled servers](https://platform.claude.com/docs/en/managed-agents/self-hosted/upgrade/special-cases#autoscaling).

       ```bash
       helm upgrade cma-server kubernetes/server/chart --namespace cma-server -f cma-server-values.yaml --wait
       ```

    4. While Helm waits, read the migration log in your first terminal. A failed migration’s log disappears, so repeat step 3 if you miss it.

       ```bash
       kubectl -n cma-server logs job/$server-migrate
       ```

       The right log shows the old release’s number after `binary:`. If you see the new release’s, run the command again.

       If the log contains `cannot downgrade`, wait for Helm to fail. Then, skip the rest of this page and [restore a database backup](https://platform.claude.com/docs/en/managed-agents/self-hosted/restore-a-backup).

    5. After Helm succeeds, deploy the sandbox chart in the second terminal. Run this command for each environment with its own Helm release name, namespace, and sandbox values file:

       ```bash
       helm upgrade cma kubernetes/chart --namespace cma -f cma-values.yaml --wait
       ```
  </Tab>

  <Tab title="Docker Compose">
    Set up the terminal where you run Compose commands:

    * Run `unset ANTHROPIC_BASE_URL ANTHROPIC_API_KEY ANTHROPIC_AUTH_TOKEN`. Otherwise, Compose passes their values to your server, which uses them for model calls.
    * If your stack uses extra Compose files, list every file in `COMPOSE_FILE`, including `docker-compose.yml` and any `docker-compose.override.yml`. For example, run `export COMPOSE_FILE=docker-compose.yml:docker-compose.egress.yml`.
    * If your stack has a custom project name, export it as `COMPOSE_PROJECT_NAME`.

    Then, replace the new stack with the old one:

    1. Run `unset CMA_SANDBOX_WORKSPACE_KEEP`, because a value in your terminal overrides the `0` in `.env`.

    2. Let idle sandboxes save their memory store files. Wait 1 minute longer than `CMA_SANDBOX_MAX_IDLE` in the new `.env`. By default, the wait is 2 minutes.

    3. In the new Compose directory, stop the sandboxes and then the rest of the stack:

       ```bash
       docker compose stop sandbox
       docker compose down
       ```

    4. In the old Compose directory, start the stack. The command waits until the server is ready.

       ```bash
       docker compose up --build -d
       ```

       If it fails, run `docker compose logs`. If the log contains `cannot downgrade`, stop here and [restore a database backup](https://platform.claude.com/docs/en/managed-agents/self-hosted/restore-a-backup).
  </Tab>
</Tabs>

## Check the result

Restart any port-forward and any workers that you stopped. Then, [start a session](https://platform.claude.com/docs/en/managed-agents/self-hosted/call-the-api#start-a-session) and ask the agent to run a command. If the command runs, start your clients again. If this check or an earlier step fails, [troubleshoot your deployment](https://platform.claude.com/docs/en/managed-agents/self-hosted/troubleshooting).

## Turn idle cleanup back on later

While idle cleanup is off, idle sessions keep their files, so watch your disk space. Leave it off for as long as either of these applies:

* **You run 0.17.x or earlier:** Wait until you upgrade again.
* **You recently restored a backup:** Wait until your usual idle limit, such as 7 days, has passed since the restore.

<Warning>
  Days with cleanup off count as idle time. Within minutes of applying the limit, you can lose the `/workspace` files of every session that’s past it.
</Warning>

When neither case applies, [copy the files that you want to keep](https://platform.claude.com/docs/en/managed-agents/self-hosted/restore-a-backup#copy-files). Then, put your limit back:

<Tabs>
  <Tab title="Kubernetes">
    In the running release’s sandbox values files, set `dispatcher.retentionDays` to the values that you wrote down. To apply them, run the sandbox chart’s `helm upgrade` for each environment from that release’s archive.
  </Tab>

  <Tab title="Docker Compose">
    Set up the terminal where you run Compose commands:

    * Run `unset ANTHROPIC_BASE_URL ANTHROPIC_API_KEY ANTHROPIC_AUTH_TOKEN`. Otherwise, Compose passes their values to your server, which uses them for model calls.
    * If your stack uses extra Compose files, list every file in `COMPOSE_FILE`, including `docker-compose.yml` and any `docker-compose.override.yml`. For example, run `export COMPOSE_FILE=docker-compose.yml:docker-compose.egress.yml`.
    * If your stack has a custom project name, export it as `COMPOSE_PROJECT_NAME`.

    Then, change the limit and apply it:

    1. In the running release’s `.env`, set `CMA_SANDBOX_WORKSPACE_KEEP` to the value that you wrote down. If you added the line, delete it instead.
    2. Wait until no session is running, because the next command stops running sandboxes.
    3. In that release’s Compose directory, run `docker compose up --build -d`.
  </Tab>
</Tabs>

## Recover files on Docker Compose

Releases 0.16.x and earlier don’t mount session volumes. Earlier files are missing from `/workspace`, and new ones last only until the sandbox stops. The volumes are still on disk, so you can [copy the files](https://platform.claude.com/docs/en/managed-agents/self-hosted/restore-a-backup#copy-files).

<Warning>
  Before you upgrade again, copy the volumes of sessions that were archived, deleted, or lost in a restore. The upgrade deletes those volumes, even with idle cleanup off.
</Warning>

For other sessions, upgrading again returns the files to `/workspace` as they were before the rollback.

## Next steps

<CardGroup cols={2}>
  <Card title="Restore a database backup" icon="stack" href="https://platform.claude.com/docs/en/managed-agents/self-hosted/restore-a-backup">
    Finish the rollback when the old release refuses your database.
  </Card>

  <Card title="Upgrade self-hosted Claude Managed Agents" icon="arrows-clockwise" href="https://platform.claude.com/docs/en/managed-agents/self-hosted/upgrade">
    Upgrade again after you’ve fixed the problem.
  </Card>
</CardGroup>