---
title: Special cases for self-hosted upgrades
url: https://platform.claude.com/docs/en/managed-agents/self-hosted/upgrade/special-cases
description: Look up the extra upgrade work for particular Kubernetes, Docker Compose, database, sign-in, and network setups of self-hosted Claude Managed Agents.
---

<Note>
  To request access to self-hosted Claude Managed Agents, contact your Anthropic account team. If you belong to a Claude Console organization that already has access, [sign in to the Claude Console](https://platform.claude.com) and switch to that organization. Then reload this page.
</Note>

Some setups need extra work when you [upgrade self-hosted Claude Managed Agents](https://platform.claude.com/docs/en/managed-agents/self-hosted/upgrade). Unless a section says otherwise, do that work while the old release is still running and change settings only in the new release’s files.

## Kubernetes and Docker Compose

### Customized deployments

Each of these customizations adds a step to every upgrade:

* **A separate database role for migrations:** Your servers need privileges on new tables to start. Set `migrate.grantTo` in the server values file (Kubernetes) or `store.migrate_grant_to` in `compose.config.yaml` (Docker Compose) to the role that your servers use.
* **The egress gateway on Kubernetes:** Build and push the [egress gateway’s image](https://platform.claude.com/docs/en/managed-agents/self-hosted/agent-identity#turn-on-the-gateway-on-kubernetes) with the same tag as the new release’s other images.
* **Your own sandbox image on Kubernetes:** Compare your Dockerfile with `kubernetes/sandbox/Dockerfile` in the new archive. Then, rebuild and push [your own sandbox image](https://platform.claude.com/docs/en/managed-agents/self-hosted/call-the-api#what-an-image-of-your-own-needs). With an outdated image, sessions can lack features or fail to start.
* **The Files API on Kubernetes:** If you [copy files in and out of sandboxes](https://platform.claude.com/docs/en/managed-agents/self-hosted/files#copy-on-kubernetes), build and push the `cma-filesync` image from the new archive. Sandbox pods can’t start without that image.
* **Agent identity on Docker Compose:** Copy the `agent-identity` directory, which holds the key that signs agent tokens, to the new Compose directory. Use `cp -a` and add `sudo` if root owns the directory. Then, repeat your `volumes:` edit in the new `docker-compose.yml`.

### Autoscaled servers

**Applies if:** You autoscale your servers on Kubernetes, and you stop them for an upgrade, a rollback, or a restore.

The server’s usual `helm upgrade` command leaves them at zero replicas. To start them, run it twice in a row:

1. Run the command with `--set server.autoscaling.enabled=false --set server.replicas=2` added. If it fails, keep those options when you retry.
2. When the servers are ready, run it without those options to turn autoscaling back on. The number of servers briefly drops to one.

If Helm reports a conflict, follow the [fix for `.spec.replicas` conflicts](https://platform.claude.com/docs/en/managed-agents/self-hosted/troubleshooting#replicas-conflict).

### Volumes of deleted sessions

**Applies if:** You upgrade from 0.16.0 or earlier on Kubernetes.

The upgrade can permanently delete the `/workspace` volumes of sessions that were deleted or lost in a restore. To keep their files, copy them while the old release is still running:

1. Find the sessions in the log of the dispatcher, which manages an environment’s sandboxes. Run this command for each environment with its namespace in place of `cma`:

   ```bash
   kubectl -n cma logs deployment/cma-dispatcher --since=6m \
     | grep "could not check the claim's session" | grep "403 Forbidden"
   ```

   Each line names a session after `session_id`. The dispatcher writes these lines every 5 minutes, so if a session is missing, wait and run the command again.

2. Copy the files that you need from those sessions’ volumes with your own Kubernetes tools.

### Earlier object and command names

**Applies if:** You first installed 0.15.0 or earlier, which uses the name `cma-onprem` where later releases use `cma-server`.

#### Kubernetes object names

With `earlierNames: true` in the server values file, your objects keep their earlier names through every upgrade. When a command in these docs names one of the following objects, use your name for it:

| Object | Name in these docs | Your name |
| ----- | ----- | ----- |
| Server’s Deployment and Service | `cma-server` | `cma-onprem` |
| Migration Job | `cma-server-migrate` | `cma-onprem-migrate` |
| Each environment’s Job | `cma-server-environment-<name>` | `cma-onprem-environment-<name>` |
| Secret for the database password | `cma-server-db` | `cma-onprem-db` |
| Secret for the inference provider’s credential | `cma-server-upstream` | `cma-onprem-upstream` |
| Secret for the server API key and encryption key | `cma-server-keys` | `cma-onprem-server` |

The setting doesn’t affect the `cma-server` namespace or the `cma-server-image` image.

#### Service names for the egress gateway

Each sandbox values file that sets `egress.mode: gateway` must name the server’s two Services, or `helm upgrade` fails. With `earlierNames: true`, add these values:

```yaml
egress:
  gateway:
    serverService: cma-onprem
    serverEgressService: cma-onprem-egress
```

With `earlierNames: false`, use `cma-server` and `cma-server-egress` instead.

#### Command names in a rollback

When you roll back, use the old release’s names in your commands:

* **0.15.0 or earlier:** The `cma-server` Compose service is named `cma-onprem`.
* **0.14.0 or earlier:** The `cma-server-admin` command is named `cma-onprem-admin`.

### Earlier Compose paths

**Applies if:** You upgrade from 0.15.0 or earlier on Docker Compose, and you added your own Compose files or mounts.

The new release keeps its Compose files one level down in `compose` and uses different paths inside containers. Make these changes in the new `.env`, `compose.config.yaml`, and Compose files, or the server can’t find your files:

| What to change | From | To |
| ----- | ----- | ----- |
| Relative paths in your own Compose files | `./bin`, for example | `../bin` |
| The server’s service in your own Compose files | `cma-onprem` | `cma-server` |
| Container paths under `/etc` | `/etc/cma-onprem/` | `/etc/cma-server/` |
| Container paths under `/run` | `/run/cma-onprem/` | `/run/cma-server/` |

In a `volumes:` line, the container path comes after the first colon. Don’t rename the host path before that colon, or Docker mounts an empty directory.

## Database

### PgBouncer in transaction mode

**Applies if:** Your servers reach the database through PgBouncer in transaction mode, including Azure’s built-in PgBouncer.

In transaction mode, release 0.20.0 needs PgBouncer 1.26 or later, or agents’ sessions can end permanently. However, the old release can stall behind 1.26 or later, so leave transaction mode before you upgrade. Requests can fail while you switch, so choose a quiet time.

In the database and any pool, allow 29 connections for each server on Docker Compose or 58 on Kubernetes. Then, switch to either of these:

* **A direct connection:** Point your servers’ connection string (`database.url` on Kubernetes) at the database itself. Change both releases’ files so that a rollback connects directly too. Then, apply the change only to the release that’s running now.
* **Session mode:** Keep PgBouncer and change its mode.

If PgBouncer changes mode without a restart, some API requests fail, and sessions can stop answering for several minutes unless you restart your servers. To switch to session mode, follow these steps:

<Steps>
  <Step title="Set the mode">
    Set `pool_mode` to `session` in `pgbouncer.ini` or in your provider’s settings, including any override for your database or user.
  </Step>

  <Step title="Reconnect your servers">
    If you run PgBouncer yourself, stop it with its `SHUTDOWN` command and start it again.

    If you reload PgBouncer instead or your provider manages it, restart your servers right after the change:

    * **Kubernetes:** Run `kubectl -n cma-server rollout restart deployment -l anthropic.com/role=server`.
    * **Docker Compose:** In the running stack’s directory, run `docker compose restart cma-server` (`cma-onprem` on 0.15.0 or earlier).
  </Step>
</Steps>

After either switch, wait for any restart to finish. Then, [start a session](https://platform.claude.com/docs/en/managed-agents/self-hosted/call-the-api#start-a-session) to check that your servers work.

When you’re sure that you’ll keep 0.20.0, you can return to transaction mode on PgBouncer 1.26 or later.

### Connection strings

Check each connection string in your [database settings](https://platform.claude.com/docs/en/managed-agents/self-hosted/configuration-reference#database).

Whichever release you upgrade from, the server starts only if your strings follow these rules:

* **Host:** Name the host in the string, in its PostgreSQL service file, or in `PGHOST`.
* **Ports:** Give either a single port or one port for each host.
* **Username:** Don’t use `:` within it.
* **Password:** Put it only after the username in a URL, in the `password` key, or in `PGPASSWORD`. Don’t put `password=` inside another value.
* **Quotes in a `key=value` string:** If another key follows `password` or `sslpassword`, put the password in single quotes. Escape any quote or backslash in it with a backslash.
* **Repeated values in a URL:** The query (the part after the `?`) must not give a different user, password, host, port, or database from the rest of the URL. If it does, keep the query’s value and delete the other.
* **TLS:** Use the `sslmode` parameter instead of `ssl`.
* **Channel binding:** Delete `channel_binding=require` if the login uses a token or any other method besides a SCRAM password.

If you upgrade from 0.17.0 or earlier, the migration or the server also fails in these cases:

* **The migration connects through a pooler in transaction mode:** Give it a direct connection in `migrate.database.url` in the server values file (Kubernetes) or in `store.migrate_database_url` (Docker Compose).
* **The strings reach different databases:** If you set `store.control_database_url` or `store.listen_database_url`, point it at the same database as `store.database_url`.

## Sign-in and access

### Your own authorization service

**Applies if:** Your own authorization service, also called a policy engine, controls access in place of the built-in roles.

Release 0.20.0 renames some of the actions that your rules allow or deny, and it splits others into narrower actions.

<Warning>
  Rules written for the old action names can silently grant more access than you intend. A rule that denies an old name doesn’t deny the new one.
</Warning>

To keep access the same, update your service before you upgrade your servers:

1. Add the new action names to your rules and grants. For the table of names, search the [documentation in the new archive](https://platform.claude.com/docs/en/managed-agents/self-hosted#where-to-start) for `authorizer@v1`.
2. Review each rule that matches actions by a pattern. For example, allowing every `list` action lets people read each other’s memories in 0.20.0.
3. In the new release’s settings (`server.config` on Kubernetes), change `auth.server/authorizer@v1` to `auth.server/authorizer@v2`. Release 0.20.0 doesn’t start with `@v1`, and the old release accepts only `@v1`.
4. If your service or its proxy checks the `X-Cma-Extension-Interface` header, have it accept both versions.

Keep the old action names in your rules for as long as you might roll back, because the old release still uses them.

### An issuer that other organizations share

**Applies if:** You upgrade from 0.17.0 or earlier, and your identity provider has one `issuer_url` for all its customers. Google and GitHub Actions are examples.

People outside your organization can get valid tokens from such a provider, so only your `roles` entries keep them out. The new release refuses to start with some unsafe entries, but it doesn’t detect them all.

Change the provider’s [issuer entry](https://platform.claude.com/docs/en/managed-agents/self-hosted/configuration-reference#issuer-entries) to follow the rules in [Providers that other organizations share](https://platform.claude.com/docs/en/managed-agents/self-hosted/configure#shared-issuer).

### An issuer without HTTPS

**Applies if:** You upgrade from 0.17.0 or earlier, and an `issuer_url` starts with `http://`. The quickstart’s [mock sign-in provider](https://platform.claude.com/docs/en/managed-agents/self-hosted/quickstart#try-the-console-on-your-server) is exempt.

The new release doesn’t start until your [identity provider](https://platform.claude.com/docs/en/managed-agents/self-hosted/configure#single-sign-on) uses HTTPS. Your server records who owns a resource by the issuer entry’s `name` and the caller’s subject, which is the ID that `subject_claim` selects.

<Warning>
  Keep the same provider, entry `name`, and subjects. Otherwise, callers can lose access to their own resources or take over someone else’s.
</Warning>

To move the issuer to HTTPS, follow these steps:

1. Check that every caller has the same subject at the HTTPS address. If not, stop and follow the [documentation in the new archive](https://platform.claude.com/docs/en/managed-agents/self-hosted#where-to-start).

2. In your other services, add the HTTPS URL to every rule that matches the issuer’s URL. If you miss a deny rule, it silently stops applying. Check these places:

   * Your own authorization service’s rules and grants
   * Rules on the `actor_iss` claim of [agent tokens](https://platform.claude.com/docs/en/managed-agents/self-hosted/configuration-reference#agent-identity)
   * Rules on headers that you fill with `from: creator_issuer`
   * Rules on `principal.issuer` in callback requests for [short-lived tokens](https://platform.claude.com/docs/en/managed-agents/self-hosted/inference-provider#short-lived-tokens)

3. Change the provider’s `iss` claim and the running release’s `issuer_url` at the same time. While they differ, your server refuses all of that provider’s tokens.

4. Set the same `issuer_url` in the new release’s settings.

### Agent token claims

**Applies if:** You upgrade from 0.17.0 or earlier, and one of your services [verifies agent tokens](https://platform.claude.com/docs/en/managed-agents/self-hosted/agent-identity#agent-identity).

The `sub` claim has a different format in the new release, so a deny rule on the old format silently stops applying. Match on `agent_id` instead. If your service trusts several issuers, match on `iss` too.

If a rule must use `sub`, have it match both its current value and the new format. The new format ends with `/issuers/<tenant>/agent/<agent-id>`, where `<tenant>` is normally `default`.

The new release also adds an `nbf` claim, set to 15 seconds before `iat`. If your service limits a token’s lifetime, measure it from `iat`. Don’t require `nbf` while you might still roll back, because the old release doesn’t send it.

## Keys and secrets

### Secrets that earlier releases could expose

A secret that an earlier release exposed stays valid until you replace it. You can fix these cases before you upgrade:

* **You gave `cma-server-admin` an environment key in place of an ID:** The key might be in the server log. Search your logs for environment keys (`sk-ant-oat01-...`) and [replace each environment key](https://platform.claude.com/docs/en/managed-agents/self-hosted/kubernetes#replace-an-environment-key-for-your-own-workers) that you find.
* **Your own worker has the server API key in an environment variable:** Agents can read the key. Remove it from the worker first. Then, replace it as you would the [sample server API key](https://platform.claude.com/docs/en/managed-agents/self-hosted/upgrade/special-cases#placeholder-key) and replace your environment keys.
* **Your own workers use the `srt` sandboxing script:** Sandbox code could read the environment key. Set up the script and its policy again from the [documentation in the new archive](https://platform.claude.com/docs/en/managed-agents/self-hosted#where-to-start). Then, replace the environment key.

If you rotated the encryption key because it might have leaked, anyone with the earlier key and an old backup can still sign workers’ tokens. Replace the signing key during the upgrade, right after you [back up the database](https://platform.claude.com/docs/en/managed-agents/self-hosted/upgrade#back-up-the-database):

1. Make sure that every server has stopped. On Docker Compose, stay in the old Compose directory and run `docker compose stop cma-server` (`cma-onprem` on 0.15.0 or earlier).

2. Run `DELETE FROM store_config WHERE key = 'worker_token_key';` in your database. The new release creates another key when it starts. On Docker Compose, use this command:

   ```bash
   echo "DELETE FROM store_config WHERE key = 'worker_token_key';" \
     | docker compose exec -T postgres sh -c 'psql -U "$POSTGRES_USER" -d "$POSTGRES_DB"'
   ```

If you’ve already upgraded, first [stop running work](https://platform.claude.com/docs/en/managed-agents/self-hosted/upgrade#run-the-upgrade). Then, follow those two steps and [start the new release](https://platform.claude.com/docs/en/managed-agents/self-hosted/upgrade#start-the-new-release) again. On Docker Compose, use the running stack’s directory throughout.

If you use the egress gateway, also look for `environment_variable` credentials whose value contains `%25` or ends in `%2`. Sandbox code could read those values. Replace them after you upgrade every egress gateway so that the replacements aren’t exposed too.

The [documentation in the new archive](https://platform.claude.com/docs/en/managed-agents/self-hosted#where-to-start) covers what else to check after a leak.

### The sample server API key

**Applies if:** You upgrade from 0.17.0 or earlier, and your server API key is the sample value `<pick-a-strong-server-api-key>`.

That value is publicly known, and the new release doesn’t start with it. Replace it on the running release while no session is running. After you restart your servers, clients that still send the sample key get a `401` error.

<Tabs>
  <Tab title="Kubernetes">
    If a tool such as Argo CD manages your deployment, turn off its automated sync, or it can undo your changes and restart what you stop. Leave it off until everything runs again and the tool’s source matches what you deployed.

    Then, replace the key:

    1. Stop your clients and any workers of your own, as in steps 1 and 2 of [Stop running work](https://platform.claude.com/docs/en/managed-agents/self-hosted/upgrade#run-the-upgrade). Wait 1 minute longer than `sandbox.idleTimeout` so that sandboxes save their memory store files. By default, the wait is 6 minutes (31 on 0.15.0 or earlier).
    2. Generate a key with `openssl rand -hex 32`.
    3. Set it as `CMA_SERVER__API_KEY` in the `cma-server-keys` Secret. Change only that value, because the Secret also holds your encryption key. If your objects have the [earlier names](https://platform.claude.com/docs/en/managed-agents/self-hosted/upgrade/special-cases#object-names), the Secret is `cma-onprem-server`.
    4. Run `kubectl -n cma-server logs -l anthropic.com/role=server --prefix --tail=-1 > incident.log`. The restart erases the logs, which you need to check for misuse.
    5. Scale the server’s Deployment to zero. When its pods are gone, scale it back up.
    6. Give the key to your clients. Then, start them and your own workers again.
  </Tab>

  <Tab title="Docker Compose">
    Set up the terminal where you run Compose commands:

    * Run `unset ANTHROPIC_BASE_URL ANTHROPIC_API_KEY ANTHROPIC_AUTH_TOKEN`. Otherwise, Compose passes their values to your server, which uses them for model calls.
    * If your stack uses extra Compose files, list every file in `COMPOSE_FILE`, including `docker-compose.yml` and any `docker-compose.override.yml`. For example, run `export COMPOSE_FILE=docker-compose.yml:docker-compose.egress.yml`.
    * If your stack has a custom project name, export it as `COMPOSE_PROJECT_NAME`.

    Then, replace the key:

    1. Stop your clients and any workers of your own, as in steps 1 and 2 of [Stop running work](https://platform.claude.com/docs/en/managed-agents/self-hosted/upgrade#run-the-upgrade). Wait 1 minute longer than `CMA_SANDBOX_MAX_IDLE` in the running release’s `.env` so that sandboxes save their memory store files. By default, the wait is 2 minutes.
    2. Generate a key with `openssl rand -hex 32`.
    3. Set it as `CMA_SERVER__API_KEY` in both the old and the new `.env`.
    4. In the terminal where you run Compose commands, go to the running release’s Compose directory. After an upgrade, that’s the new directory. Run `docker compose logs --no-color > incident.log`. The restart erases the logs, which you need to check for misuse.
    5. Run `docker compose up -d` to restart the server.
    6. Give the key to your clients. Then, start them and your own workers again.
  </Tab>
</Tabs>

In case someone used the sample key, [revoke any environment key](https://platform.claude.com/docs/en/managed-agents/self-hosted/kubernetes#replace-an-environment-key-for-your-own-workers) that you don’t recognize. Check your agents and vault credentials for changes too. The [documentation in the new archive](https://platform.claude.com/docs/en/managed-agents/self-hosted#where-to-start) has further checks for a leaked key.

## Network

### Proxies, firewalls, and model gateways

**Applies if:** You upgrade from 0.16.0 or earlier, and traffic to or from your server passes through a proxy, firewall, or model gateway.

#### Traffic to your server

<Warning>
  On Kubernetes, the dispatcher that manages sandboxes can delete sessions’ files if you change its proxy or `ANTHROPIC_BASE_URL` while it runs.
</Warning>

To change the dispatcher’s proxy or address on Kubernetes, follow these steps:

1. Follow [Stop running work](https://platform.claude.com/docs/en/managed-agents/self-hosted/upgrade#run-the-upgrade) through step 3, which stops the dispatcher and its sandboxes. Leave your servers running.
2. Set up the new proxy or address and read a session through it. Continue only when that request returns `200`.
3. Add any dispatcher settings to both releases’ sandbox values files. Apply them with the running release’s chart and [resolve any `.spec.replicas` conflict](https://platform.claude.com/docs/en/managed-agents/self-hosted/troubleshooting#replicas-conflict). After they apply, start each environment’s dispatcher with `kubectl -n cma scale deployment cma-dispatcher --replicas=1`, changing only the namespace.
4. Start your own workers and your clients again.

Requests to the new release can fail in these cases:

* **Your proxy or firewall has rules for `/cma-onprem/` paths:** Add the same rules for `/cma-server/`, which the new release calls. Keep the old rules too, because old sandboxes and the console on your server still use them.
* **A Kubernetes dispatcher’s `ANTHROPIC_BASE_URL` answers with a redirect:** Set it to your server’s final address, because the new dispatcher doesn’t follow redirects.

#### Traffic to your inference provider

Model calls from the new release can fail in these cases:

* **A proxy adds `cache_control` to model calls:** Turn off that behavior.
* **A proxy filters requests to the Claude API:** Allow the `anthropic-beta` header and the `thinking.block_binding` field. If you can’t, [turn off earlier thinking](https://platform.claude.com/docs/en/managed-agents/self-hosted/configuration-reference#earlier-thinking).
* **An `anthropic-messages` model gateway rejects streaming:** Set `inference.gateway.streaming` to `false`.
* **An `anthropic-messages` model gateway rejects web tools:** Delete every `web_tools` setting. Your server then refuses agents that name a web tool and leave that tool on. Other agents lose the tools with no error.

### Custom headers and telemetry

Release 0.20.0 treats these settings differently from 0.18.0:

* **Custom headers:** The server reads an underscore in an `inference.headers` name as a hyphen, and it doesn’t start with a reserved or repeated name. For example, delete `x_api_key`, which becomes the reserved `x-api-key`. If two names differ only by `_` and `-`, keep one.
* **Trace export:** If you export traces, the server forwards a caller’s `tracestate` header along with `traceparent`. Allow `tracestate` on any MCP server or model gateway that rejects unknown headers.
* **Log export:** Unset `OTEL_LOGS_EXPORTER`, which 0.18.0 ignores, unless you want to export the server log. With `otlp`, the log goes to your OpenTelemetry collector, and its lines can identify people. With a value other than `otlp`, `console`, or `none`, the server doesn’t start.

## Next steps

<CardGroup cols={2}>
  <Card title="Upgrade self-hosted Claude Managed Agents" icon="arrows-clockwise" href="https://platform.claude.com/docs/en/managed-agents/self-hosted/upgrade">
    Return to the upgrade steps.
  </Card>

  <Card title="Self-hosted Claude Managed Agents troubleshooting" icon="tool" href="https://platform.claude.com/docs/en/managed-agents/self-hosted/troubleshooting">
    Fix an upgrade that hangs or fails.
  </Card>
</CardGroup>