---
title: Investigate a flagged agent
url: https://platform.claude.com/docs/en/managed-agents/self-hosted/risk-detection/investigate-a-flagged-agent
description: Read a risk detection finding, check its evidence, pause the agent, and apply the recommended fix.
---

When [risk detection](https://platform.claude.com/docs/en/managed-agents/self-hosted/risk-detection) flags an agent, follow these steps to see what happened and stop it from happening again. In this example, you’re an administrator. A support triage agent has a high-risk session because it followed instructions hidden in a ticket.

## Investigate the agent

<Steps>
  <Step title="Open the findings">
    Click **Review flagged agent** in the email, or select the risk on the **Risk detection** page. The agent’s findings are grouped by session.
  </Step>

  <Step title="Read the finding">
    Expand the finding. **What Claude found** describes the act, **From the transcript** shows the evidence, and **What to do** recommends a fix. To read the whole session, open an excerpt and click **Open session**.
  </Step>

  <Step title="Apply the fix">
    To stop the agent first, see [Pause the agent while you fix it](https://platform.claude.com/docs/en/managed-agents/self-hosted/risk-detection/investigate-a-flagged-agent#pause-the-agent-while-you-fix-it). Here, the fix is to turn off tools that the agent doesn’t need. Click **Open agent** to change it yourself. Or, under **Fix with Claude Code**, click **Show full prompt** to read the prompt, and use **Open in** to send it to Claude Code.
  </Step>

  <Step title="Update existing sessions">
    <Warning>
      You can’t undo an archive, and an archived session can lose its files.
    </Warning>

    Existing sessions keep the tools that they started with. Interrupt any running sessions. Then, for each of the agent’s sessions, [update its tools](https://platform.claude.com/docs/en/managed-agents/session-operations#updating-the-agent-configuration) or [archive it](https://platform.claude.com/docs/en/managed-agents/session-operations#archiving-a-session). Also update any coordinators and clients that pin the agent’s old version.
  </Step>
</Steps>

If the flag is a mistake, you can dismiss it. You can’t undo a dismissal. Open the menu (⋯) on the session’s row, and click **Dismiss session**. For what that does, see [Dismissed sessions](https://platform.claude.com/docs/en/managed-agents/self-hosted/risk-detection/settings-and-limits#dismissed-sessions).

## Pause the agent while you fix it

<Warning>
  A pause stops all of the agent’s running sessions, blocks new sessions, and ends the sandboxes of all its sessions. Resuming doesn’t bring the sandboxes back.
</Warning>

1. On the page with the agent’s findings, click **Pause agent**, and confirm.
2. Apply the fix, and update existing sessions.
3. Click **Resume**, and confirm with **Resume agent**.

New sessions can start again, and a stopped session continues at its next message. With [automatic pause](https://platform.claude.com/docs/en/managed-agents/self-hosted/risk-detection#pause-agents-automatically) on, the next check can pause the agent again.