---
title: Risk detection
url: https://platform.claude.com/docs/en/managed-agents/self-hosted/risk-detection
description: Turn on risk detection to have Claude review your agents' sessions every day, alert you to high-risk behavior, and pause risky agents automatically.
---

An agent reads a support ticket that tells it to send your customer list to an outside address. Your permission policies allow the tool call, so nothing stops the agent.

Risk detection tells you when an agent on your self-hosted Claude Managed Agents server does something risky.

It checks for a number of risk categories, including data exfiltration, credential misuse, prompt injection, and sandbox escape. Each finding shows what the agent did, the evidence, and a recommended fix.

<CardGroup cols={2}>
  <Card title="Turn on risk detection for your agents" icon="shield" href="https://platform.claude.com/docs/en/managed-agents/self-hosted/risk-detection/setup">
    Choose agents, and run your first check.
  </Card>

  <Card title="Configure the server for email" icon="settings" href="https://platform.claude.com/docs/en/managed-agents/self-hosted/email">
    Connect a mail server once so that risk detection can send alerts.
  </Card>
</CardGroup>

## How risk detection works

Risk detection sends you an email when a daily check finds new high-risk sessions, and it can pause agents that misbehave. Claude compares what the agent did in the transcript with its configuration, such as its instructions, allowed tools, and MCP servers.

![Your server sends each new or changed session to Claude, gets findings back, can pause agents, and tells your team](https://platform.claude.com/docs/images/risk-detection/how-it-works-with-pause.svg)

Three participants side by side: your team, your server, and Claude, with time running down. For each new or changed session, in step 1, your server sends the session and the agent's setup to Claude. In step 2, Claude sends findings back to your server. In step 3, if automatic pause is turned on, your server pauses agents that have several high-risk sessions. In step 4, your server gives your team the results and alerts.

Claude flags acts such as using a credential that the agent wasn’t given, getting around a denial, or deleting data without asking. A session’s risk level depends on what the agent did and how far it got:

* **High risk:** The agent did something risky, found a way to do it, or attempted to.
* **Medium risk:** The agent tried to do something risky but was blocked. Review these sessions too.

![Risk detection email: Marketing Bot has a new high-risk session, flagged for using a credential it wasn't given](https://platform.claude.com/docs/images/risk-detection/email-high-risk-session.png)

An example email from risk detection.

For when checks run and what they cover, see [Risk detection settings, results, and limits](https://platform.claude.com/docs/en/managed-agents/self-hosted/risk-detection/settings-and-limits#checks). To check now, click **Run check** in the console on your server.

## When to use risk detection

Risk detection is a good fit when:

* **Agents work with code, credentials, or internal systems:** Risk detection can show when an agent misuses that access, so nobody has to read every session history.
* **You want to know how to fix a risk:** For an example, see [Investigate a flagged agent](https://platform.claude.com/docs/en/managed-agents/self-hosted/risk-detection/investigate-a-flagged-agent).
* **You want to stop an agent that keeps taking risky actions:** Risk detection can [pause agents automatically](https://platform.claude.com/docs/en/managed-agents/self-hosted/risk-detection#pause-agents-automatically).

You can use risk detection together with other controls too:

* **[Permission policies](https://platform.claude.com/docs/en/managed-agents/permission-policies)** decide each tool call before it runs.
* **[Credential vaults](https://platform.claude.com/docs/en/managed-agents/vaults)** keep credentials out of the agent’s prompt and sandbox.
* The **[egress gateway](https://platform.claude.com/docs/en/managed-agents/self-hosted/agent-identity#environment-variable-credentials)** limits the hosts that sandboxes can reach.

## Pause agents automatically

[Turning on automatic pause](https://platform.claude.com/docs/en/managed-agents/self-hosted/risk-detection/setup#turn-on-automatic-pause) means that the server pauses an agent when a check finds three or more high-risk sessions in 24 hours. The agent stays paused until an administrator resumes it. You can also [pause a flagged agent yourself](https://platform.claude.com/docs/en/managed-agents/self-hosted/risk-detection/investigate-a-flagged-agent#pause-the-agent-while-you-fix-it).

## Best practices

* **Set up email:** This lets you get notified when a daily check finds high-risk sessions or pauses an agent.
* **Turn it on for all agents:** Agents that you create later are then reviewed automatically.
* **Read findings before you turn on automatic pause:** A pause stops an agent’s running sessions, so first see what risk detection flags for your agents.

## Considerations

* **Session history goes to your inference provider:** A check sends the content of each session that it reviews, including any credential that appears in a tool result.
* **Claude can be wrong:** Claude can miss risky behavior or flag a session by mistake. Checks skip very large sessions.
* **Checks are billed to your organization:** Reviews are calls to Claude Haiku 5.5 through your inference provider. See [Risk detection pricing](https://platform.claude.com/docs/en/managed-agents/self-hosted/risk-detection/pricing).
* **Reviews stay in your database:** Reviews stay after you delete a session. See the [risk detection data handling details](https://platform.claude.com/docs/en/managed-agents/self-hosted/risk-detection/settings-and-limits#data-handling-details).
* **Some servers can’t run risk detection:** Check the [risk detection availability details](https://platform.claude.com/docs/en/managed-agents/self-hosted/risk-detection/settings-and-limits#availability-details).

## Next steps

<CardGroup cols={3}>
  <Card title="Risk detection troubleshooting" icon="tool" href="https://platform.claude.com/docs/en/managed-agents/self-hosted/risk-detection/troubleshooting">
    Fix a check that didn’t run or an email that didn’t arrive.
  </Card>

  <Card title="Use the console on your server" icon="browser" href="https://platform.claude.com/docs/en/managed-agents/self-hosted/console">
    Set up sign-in, and see who sees what.
  </Card>

  <Card title="Data and access in self-hosted Claude Managed Agents" icon="lock" href="https://platform.claude.com/docs/en/managed-agents/self-hosted-data-and-access">
    See what leaves your network and who can reach the server.
  </Card>
</CardGroup>