---
title: Risk detection pricing
url: https://platform.claude.com/docs/en/managed-agents/self-hosted/risk-detection/pricing
description: See how risk detection is billed, which sessions a check reviews, and how to control spend.
---

This page lists how [risk detection](https://platform.claude.com/docs/en/managed-agents/self-hosted/risk-detection) is billed and what limits its spend.

## Rates

Each review calls Claude Haiku 5.5 through your server’s [inference provider](https://platform.claude.com/docs/en/managed-agents/self-hosted/inference-provider), which bills you for the calls. For the model’s rates on the Claude API, see [Model pricing](https://platform.claude.com/docs/en/about-claude/pricing#model-pricing).

## How usage is counted

The first check reviews [sessions from the last 28 days](https://platform.claude.com/docs/en/managed-agents/self-hosted/risk-detection/settings-and-limits#what-a-check-covers). Then, the daily check reviews new and changed sessions since the last check.

Administrators see the last completed check’s cost on the **Risk detection** page.

## Controlling spend

* **Agents:** An administrator can [select fewer agents](https://platform.claude.com/docs/en/managed-agents/self-hosted/risk-detection/setup#turn-on-risk-detection) to review.
* **Daily limit:** Checks stop at a daily spend limit of $2,000 USD at [list prices](https://platform.claude.com/docs/en/about-claude/pricing#model-pricing).