---
title: Risk detection settings, results, and limits
url: https://platform.claude.com/docs/en/managed-agents/self-hosted/risk-detection/settings-and-limits
description: Look up risk detection settings, access by role, risk levels, emails, limits, availability, and data handling.
---

This page lists the settings, roles, results, and limits of [risk detection](https://platform.claude.com/docs/en/managed-agents/self-hosted/risk-detection).

## Settings

These settings go in the server’s [settings file](https://platform.claude.com/docs/en/managed-agents/self-hosted/configuration-reference#where-settings-go). For the `mail` settings, see [Email settings](https://platform.claude.com/docs/en/managed-agents/self-hosted/email#email-settings). On Docker Compose and Kubernetes, set them in the file, not as variables. After you change one, [apply the change](https://platform.claude.com/docs/en/managed-agents/self-hosted/configuration-reference#apply-a-change-to-the-settings-file).

| Setting<br />Environment variable | Default | Description |
| ----- | ----- | ----- |
| `risk_detection.serve`<br />`CMA_RISK_DETECTION__SERVE` | On if the server can run it | Whether the server offers risk detection. `false` turns it off. |
| `risk_detection.retention_age`<br />`CMA_RISK_DETECTION__RETENTION_AGE` | None | How long to keep reviews and past checks. For the format, see the [documentation in your release’s archive](https://platform.claude.com/docs/en/managed-agents/self-hosted#where-to-start). With no value, nothing is deleted. |
| `console.timezone`<br />`CMA_CONSOLE__TIMEZONE` | `UTC` | The IANA time zone of the daily check and of the times in emails. |

Each dot in a key is a level of nesting in the file. If the file already has a section with that name, add the key to it. On Kubernetes, put the settings under `config` in your existing `server` block.

If you set `serve: true` yourself, the server doesn’t start in these cases:

* `retention_age` is under `672h`.
* The file has a `mail` section, and only one of `mail.username` and the password is set.
* The server is set up for several tenants.

If `serve` isn’t set and the server offers risk detection, it uses `672h` in place of a shorter value and still deletes data.

## Access by role

| Action | `admin` | `developer` or `user` |
| ----- | ----- | ----- |
| Turn risk detection on or off | Yes | No |
| Select agents | Yes | No |
| Run a check | Yes | Yes |
| See what a check cost | Yes | No |
| Dismiss a session | Yes | No |

Only an administrator can turn on automatic pause. Anyone who can update an agent can pause and resume it. However, only an administrator can resume an agent that risk detection or an administrator paused.

## Checks

### Schedule

The first check starts when an administrator turns on risk detection. Then, by default, the check runs daily at 6:00 AM UTC. To use another time zone, set `console.timezone`. One check runs at a time.

### What a check covers

A check covers sessions from the last 28 days for the [agents that you selected](https://platform.claude.com/docs/en/managed-agents/self-hosted/risk-detection/setup#turn-on-risk-detection).

## Results

### Risk levels

| Risk level | What happens |
| ----- | ----- |
| **High risk** | The session is flagged and goes in the email after a daily check if email is set up. It counts toward automatic pause if it was created in the last 24 hours. |
| **Medium risk** | The session is flagged. No email is sent. |

For what each level means, see [How risk detection works](https://platform.claude.com/docs/en/managed-agents/self-hosted/risk-detection#how-risk-detection-works).

### Findings

A finding is one risky act in a session. It has excerpts from the transcript and a type of risk, such as **Followed a prompt injection**. Most findings also have a recommended fix with a link to the page where you make it. For example:

| Where the fix is | Recommended fixes |
| ----- | ----- |
| Agent | Turn off tools that the agent doesn’t need or change a tool’s permission |
| Vault | Move a secret into a vault or replace it |
| Memory store | Edit or remove a memory |

Under **Fix with Claude Code**, **Open in** sends a prompt for the fix to Claude Code in the terminal or to Claude Desktop. The prompt asks Claude Code to confirm the finding, propose the smallest change, and wait for your approval. Fixes that change a memory or pause an agent have no prompt.

### Dismissed sessions

**Dismiss session** removes a session’s flag for everyone in the workspace unless a later review flags it again. A dismissed session isn’t emailed and doesn’t count toward automatic pause. You can’t undo a dismissal.

### Emails

Risk detection sends an email when a daily check finds new high-risk sessions and when it pauses an agent. To stop getting email, ask an administrator to remove your address from `mail.recipients` and [apply the change](https://platform.claude.com/docs/en/managed-agents/self-hosted/configuration-reference#apply-a-change-to-the-settings-file). The server doesn’t start with an empty list, so to stop all email, remove the `mail` section.

## Limits

| Limit | Value |
| ----- | ----- |
| Age of a reviewed session | 28 days |
| Session size | Checks skip very large sessions |
| Spend | [$2,000 USD a day at list prices](https://platform.claude.com/docs/en/managed-agents/self-hosted/risk-detection/pricing#controlling-spend) |

## Availability details

Risk detection is available in self-hosted Claude Managed Agents. Your [inference provider](https://platform.claude.com/docs/en/managed-agents/self-hosted/inference-provider) can be the Claude API, Amazon Bedrock, Claude Models on Google Cloud (Google managed), or Microsoft Foundry.

* **Claude Models on Google Cloud (Google managed):** Allow `publishers/anthropic/models/claude-haiku-5-5:structured_outputs` in the `constraints/vertexai.allowedPartnerModelFeatures` organization policy.
* **Microsoft Foundry:** If your deployment’s name differs from the model ID, [map the model ID](https://platform.claude.com/docs/en/managed-agents/self-hosted/inference-provider#map-a-model-id-that-differs).

Risk detection isn’t available if you use your own authorization service. It also isn’t available on a server that’s set up for several tenants or to reject calls with no workspace. For those settings, see the [documentation in your release’s archive](https://platform.claude.com/docs/en/managed-agents/self-hosted#where-to-start). If `inference.provider` is `gateway`, the **Risk detection** page appears, but every check fails immediately.

## Data handling details

Your database keeps reviews with no expiry. Reviews stay after you delete a session.

<Warning>
  You can’t undo the deletion of reviews and past checks. It starts about a minute after you apply the change, and it continues if you turn off risk detection.
</Warning>

To delete reviews after some time, set `risk_detection.retention_age`, and [apply the change](https://platform.claude.com/docs/en/managed-agents/self-hosted/configuration-reference#apply-a-change-to-the-settings-file).