---
title: Risk detection troubleshooting
url: https://platform.claude.com/docs/en/managed-agents/self-hosted/risk-detection/troubleshooting
description: Fix risk detection checks that don't run or finish, and emails that don't arrive.
---

This page lists what the console on your server, the emails, and the server log show when [risk detection](https://platform.claude.com/docs/en/managed-agents/self-hosted/risk-detection) doesn’t work.

## Before you change anything

Search the server log before you restart the server. On Docker Compose, run `docker compose logs migrate cma-server`. On Kubernetes, run `kubectl -n cma-server logs -l anthropic.com/role=server --tail=-1 --prefix`.

Run `docker compose up` only in a terminal with no `ANTHROPIC_`, `CMA_`, `SSL_CERT_`, or proxy variables set. Use the same `COMPOSE_FILE` value or `-f` options that started the stack.

## Checks

### Risk detection isn’t in the console

Check these causes:

* **Authorization service:** Risk detection is off if you use your own authorization service.
* **Tenants:** Risk detection is off on a server that’s set up for several tenants or to reject calls with no workspace. The startup log has `risk_detection.serve stays off`.
* **Release:** [Upgrade your server](https://platform.claude.com/docs/en/managed-agents/self-hosted/upgrade) to a release that includes risk detection.
* **Setting:** If `risk_detection.serve` is `false`, remove it from the settings file, and [apply the change](https://platform.claude.com/docs/en/managed-agents/self-hosted/configuration-reference#apply-a-change-to-the-settings-file). On Docker Compose, if `.env` sets `CMA_RISK_DETECTION__SERVE`, delete that line, and follow the [Docker Compose restart step](https://platform.claude.com/docs/en/managed-agents/self-hosted/email#set-up-email).
* **Database tables:** If the startup log has `the database has not applied`, run the migration again. On Kubernetes, [apply the change](https://platform.claude.com/docs/en/managed-agents/self-hosted/configuration-reference#apply-a-change-to-the-settings-file), which runs it. On Docker Compose, run `docker compose up -d` and then `docker compose restart cma-server`. Otherwise, run `cma-server migrate`, and restart the servers.
* **Database privileges:** If the startup log has `lacks privileges` or `could not be checked`, the servers’ database role needs privileges on the new tables. On Kubernetes, set `migrate.grantTo` in your values file to the role’s name, and [apply the change](https://platform.claude.com/docs/en/managed-agents/self-hosted/configuration-reference#apply-a-change-to-the-settings-file). If you run `cma-server migrate` yourself, set `CMA_STORE__MIGRATE_GRANT_TO` to the servers’ role, and run the command as the role that owns the tables. Then, restart the servers.
* **Proxy:** Have every proxy pass `/cma-server/console/features` with the caller’s `Authorization` header.

### The page says “Last check couldn’t start”

Look in the server log for the reason. The server’s setup stopped the check, for example because `inference.provider` is `gateway`. See the [availability details](https://platform.claude.com/docs/en/managed-agents/self-hosted/risk-detection/settings-and-limits#availability-details). If an earlier check completed, the page shows **Failed** instead.

### The page says “Failed” or “Last check didn’t finish”

Click **Run check**, or wait for the next check. If it fails again, search the server log for `call failed`, where `status` is your inference provider’s answer. Check that the server’s inference credential can call `claude-haiku-5-5`, and that you’ve met the [provider’s requirements](https://platform.claude.com/docs/en/managed-agents/self-hosted/risk-detection/settings-and-limits#availability-details).

A check also fails if the server shuts down while it runs. If the **Failed** label’s tooltip says that the server’s setup stopped the check, look in the server log for the reason.

### The page says “Risk detection limit reached”

Wait until 12:00 AM UTC, when the [daily spend limit](https://platform.claude.com/docs/en/managed-agents/self-hosted/risk-detection/pricing#controlling-spend) resets. Then, click **Run check**, or wait for the daily check. The page can also show **Couldn’t check any sessions**. To stay under the limit, an administrator can select fewer agents.

### A check never finishes

Wait for it to clear. If the server crashes during a check, that check blocks new checks and clears 20 hours after it started. Turning risk detection off and on doesn’t clear it. Until then, the server log can show `waits for an open run`.

### Some sessions weren’t reviewed

Search the server log for `call failed`, `no usable reply`, `session not reviewed`, and `session left out`. These lines name the sessions. The page shows only a count, such as **Last checked 6 of 9 sessions**. If the gap grows, the server might have lost access to the model. Sessions are also left out if they’re too large or the check reached a limit.

## Email

### No email arrives for a flagged session

Risk detection emails about flagged sessions only when a daily check finds new high-risk ones. A check that fails or reaches the spend limit sends no email. Risk detection never emails about sessions that a daily check found while the server had no `mail` settings. It emails about a session that you dismissed only if a later review flags it again. After a restart fails a daily check, the email waits for the next daily check. If an email was due, [send a test email](https://platform.claude.com/docs/en/managed-agents/self-hosted/email#check-the-result), and search the server log for `risk detection email` and `refused some addresses`.

### Emails have no link to the console

Set `console.url`, and [apply the change](https://platform.claude.com/docs/en/managed-agents/self-hosted/configuration-reference#apply-a-change-to-the-settings-file). See [Email settings](https://platform.claude.com/docs/en/managed-agents/self-hosted/email#email-settings).

## Paused agents

### An agent is paused again after you resume it

The agent still meets the rule in [Pause agents automatically](https://platform.claude.com/docs/en/managed-agents/self-hosted/risk-detection#pause-agents-automatically), so the next check can pause it again.

### You can’t resume an agent

Ask an administrator. Only an administrator can resume an agent that risk detection or an administrator paused. If the agent’s page has no **Resume**, risk detection might be off on the server. See [Risk detection isn’t in the console](https://platform.claude.com/docs/en/managed-agents/self-hosted/risk-detection/troubleshooting#risk-detection-isnt-in-the-console).

## Settings errors

The server log shows messages that contain this text. The `check-mail` command also shows the mail ones. After a fix, restart the server as in [Set up email](https://platform.claude.com/docs/en/managed-agents/self-hosted/email#set-up-email).

| Message | Fix |
| ----- | ----- |
| `mail.port: 465 is a port for TLS from the first byte` | Use port `587`. |
| `mail.username is set and the mail password is not` | Set `CMA_MAIL__PASSWORD`, or remove `mail.username`. |
| `the CMA_MAIL__PASSWORD environment variable is set and mail.username is not` | Set `mail.username`, or remove the variable. |
| `must be one plain email address` | Write `local@domain` with no display name. |
| `the server does not offer the upgrade` | Use a mail server or port that offers STARTTLS. |
| `the certificate is signed by an authority this host does not trust` | Use a certificate from an authority that your server trusts. To trust your own, see [Trust your own certificate authority](https://platform.claude.com/docs/en/managed-agents/self-hosted/email#trust-your-own-certificate-authority). |
| `the certificate is not valid for the configured host` | Set `mail.host` to a name on the certificate. |
| `the server offers no sign-in form this sender can use` | Turn on `PLAIN` or `LOGIN` sign-in on the mail server. |
| `the server answered 535` | Fix `mail.username` or the password. |
| `i/o timeout`, `connection refused`, or `lookup` | Check `mail.host` and `mail.port`, and that your server can reach them directly. |
| `a key is written twice` | Merge the two sections with the same name in the settings file. |
| `console.url is not an https URL` | Use an `https` address. |
| `console.url carries a path` | Give only the scheme, host, and port. |