---
title: Dynamic workflows for self-hosted Claude Managed Agents
url: https://platform.claude.com/docs/en/managed-agents/self-hosted/dynamic-workflows
description: See where workflow scripts run on your server, limit what a run spends, end a run, or turn dynamic workflows off.
---

<Note>
  To request access to self-hosted Claude Managed Agents, contact your Anthropic account team. If you belong to a Claude Console organization that already has access, [sign in to the Claude Console](https://platform.claude.com) and switch to that organization. Then reload this page.
</Note>

With [dynamic workflows](https://platform.claude.com/docs/en/managed-agents/multiagent-orchestration#dynamic-workflows), an agent takes on a large task by writing a script that starts many agents and combines their results. Your self-hosted Claude Managed Agents server runs the script in the background as a workflow run. Dynamic workflows are in beta.

## When to adjust dynamic workflows

Adjust dynamic workflows when you:

* Need to limit what one task can spend on model requests
* Have background work that you need to stop
* Don’t allow code that an agent wrote to run outside a sandbox

Dynamic workflows are on by default. Keep them on if your organization accepts agent-written code that runs outside a sandbox.

An agent whose multiagent type is `multiagent_20261001` has workflows unless its definition turns them off. It can start a run without being asked.

<Warning>
  After the first workflow run, even a failed one, releases that predate dynamic workflows can’t start on your database. To [roll back](https://platform.claude.com/docs/en/managed-agents/self-hosted/roll-back#choose-how-to-roll-back) to one, you must restore a backup from before that run and lose later changes. To prevent a first run, [turn off dynamic workflows](https://platform.claude.com/docs/en/managed-agents/self-hosted/dynamic-workflows#turn-off).
</Warning>

## How workflows run on your server

To review hundreds of documents, an agent might write a script that starts one agent for each document. The script and its agents have different access:

* **The script runs inside your server’s process:** It’s the only agent-written code that does. An interpreter keeps it from reaching files, the network, other programs, environment variables, credentials, and other sessions. There is no sandbox around the interpreter.
* **The agents run as threads of the same session:** An agent that the script defines has the tools, credentials, and permission policies of the session’s agent.

## Limit what a run spends

By default, one run can start 1,000 agents, and a run can last about a day. To limit the cost, have your clients set a [session budget](https://platform.claude.com/docs/en/managed-agents/budgets) on each session whose agent has workflows.

When a session reaches its budget, each running agent finishes its current model request, so a run can spend several times a small budget.

To limit spending further, lower these [dynamic workflow settings](https://platform.claude.com/docs/en/managed-agents/self-hosted/configuration-reference#dynamic-workflows-on-your-server) in the [settings file](https://platform.claude.com/docs/en/managed-agents/self-hosted/configuration-reference#where-settings-go) and [apply the change](https://platform.claude.com/docs/en/managed-agents/self-hosted/configuration-reference#apply-a-change-to-the-settings-file):

* **For a smaller overrun:** Let fewer agents work at once. Lower `workflows.max_live_threads_per_run` for each new run and `workflows.max_live_threads` for all of a session’s runs.
* **For smaller runs:** Lower `workflows.max_agents_per_run`, the number of agents that each new run can start.

## End a run

A run that you end can’t be resumed. First, list the open runs to find the session ID and the run ID:

<Tabs>
  <Tab title="Kubernetes">
    ```bash
    kubectl -n cma-server exec deployment/cma-server -- /usr/local/bin/cma-server sched -config /etc/cma-server/config.yaml runs
    ```

    If your server values file sets `earlierNames: true`, use the [earlier object names](https://platform.claude.com/docs/en/managed-agents/self-hosted/upgrade/special-cases#object-names) in this command.
  </Tab>

  <Tab title="Docker Compose">
    Run this command from the directory that holds `docker-compose.yml`:

    ```bash
    docker compose exec cma-server sh -ec '
      case "$(uname -m)" in x86_64) plat=linux_amd64 ;; aarch64) plat=linux_arm64 ;; esac
      exec "/opt/cma-server/bin/$plat/cma-server" sched -config /etc/cma-server/config.yaml runs'
    ```
  </Tab>
</Tabs>

Then, run the command again with one of the following in place of `runs`:

* **To end one run:** `end-run <session-id> <run-id>`
* **To end all of a session’s runs:** `end-run <session-id> --all`

The session’s agent can still start another run. To prevent that, save any files that you need and then [archive the session](https://platform.claude.com/docs/en/managed-agents/session-operations#archiving-a-session).

## Turn off dynamic workflows

While dynamic workflows are off, you can’t start a session with an agent that still has them. To turn them off and keep those agents working, follow these steps:

1. List your agents and find those whose multiagent type is `multiagent_20261001`. Have their owners turn workflows off in the [agent’s workflow settings](https://platform.claude.com/docs/en/managed-agents/multiagent-orchestration#turn-on-dynamic-workflows).

2. If a [scheduled deployment](https://platform.claude.com/docs/en/managed-agents/self-hosted/scheduled-deployments) or a client uses an earlier version of one of those agents, ask its creator to switch to the new version.

3. Add this setting to the [settings file](https://platform.claude.com/docs/en/managed-agents/self-hosted/configuration-reference#where-settings-go) (not to `.env`) and [apply the change](https://platform.claude.com/docs/en/managed-agents/self-hosted/configuration-reference#apply-a-change-to-the-settings-file):

   ```yaml
   workflows:
     enabled: false
   ```

4. To check the result, try to create an agent with this multiagent configuration:

   ```json
   { "type": "multiagent_20261001", "workflows": { "type": "enabled" } }
   ```

   Your server returns a `400` error that includes `this server runs no workflows`.

Runs that are already open continue until they finish or you [end each run](https://platform.claude.com/docs/en/managed-agents/self-hosted/dynamic-workflows#end-a-run).

## Considerations

With the default `scheduler.max_concurrent_turns`, each server runs up to 128 workflow agents at once, on top of its 128 other turns. If your runs often approach that number, give each server 4 vCPUs and 8 GiB of memory, plus 1 GiB if you use the Files API. On Kubernetes, set `requests.cpu` and `limits.memory` under `server.resources` in the server values file. On Docker Compose, size the host.

## Next steps

<CardGroup cols={2}>
  <Card title="Workflow runs" icon="play" href="https://platform.claude.com/docs/en/managed-agents/workflow-runs">
    Follow a run’s states and events from your client.
  </Card>
</CardGroup>