---
title: Files API for self-hosted Claude Managed Agents
url: https://platform.claude.com/docs/en/managed-agents/self-hosted/files
description: Give your server a file store so that clients can give files to an agent and download the files that it writes.
---

<Note>
  To request access to self-hosted Claude Managed Agents, contact your Anthropic account team. If you belong to a Claude Console organization that already has access, [sign in to the Claude Console](https://platform.claude.com) and switch to that organization. Then reload this page.
</Note>

The Files API lets your clients upload an image or a document once and show it to an agent in any message by its ID. On a self-hosted Claude Managed Agents server, the Files API is in preview, and it’s off until you provide a file store. That’s a bucket or, for servers on one host, a directory.

## When to use the Files API

Use the Files API when you:

* Have images or documents that you want an agent to read
* Want an agent to work on files in its sandbox and return the results
* Want to reuse a file across messages or sessions without uploading it again

## What works on your server

Clients can upload files, list them, read their metadata, and delete them, but they can’t download an upload. When a message uses a file in an `image` or `document` block, your server includes the file in the session’s model requests.

Your server can also copy files in and out of sandboxes:

* **Files in:** A file that you attach as a session resource appears under `/mnt/session/uploads`, where it’s read-only.
* **Files out:** Clients can [download the files](https://platform.claude.com/docs/en/managed-agents/self-hosted/files#download-outputs) that an agent writes under `/mnt/session/outputs`. Your server tells the agent about that directory.

On Docker Compose, copying starts when you turn on the Files API. On Kubernetes, you also [turn on copying](https://platform.claude.com/docs/en/managed-agents/self-hosted/files#copy-on-kubernetes). Workers that you start yourself need another way to [move data in and out](https://platform.claude.com/docs/en/managed-agents/self-hosted/sandbox-files#move-data).

## Turn on the Files API

The file store holds each file’s contents. A database backup doesn’t include them, and your server doesn’t encrypt them. Back up and encrypt the store yourself.

Give only this deployment access to the store. A server that runs on a copy of your database, such as for staging, can delete your files.

<Tabs>
  <Tab title="Kubernetes">
    To store files in a bucket, follow these steps:

    1. Create a private bucket that holds nothing else. Don’t give it rules that delete, archive, or lock objects. On AWS, create it in the same account as your server’s identity.

    2. Give your server’s [workload identity](https://platform.claude.com/docs/en/managed-agents/self-hosted/inference-provider#give-the-server-a-cloud-credential) the following access to the bucket:

       * **Amazon S3:** Permission to get, put, delete, and list objects, and to abort multipart uploads
       * **Google Cloud Storage:** The Storage Object User role
       * **Azure Blob Storage:** The Storage Blob Data Contributor role

    3. In the `server` block of your server values file, name the store and add 1 GiB of memory. This example uses Azure Blob Storage and starts from the chart’s default memory:

       ```yaml
       server:
         resources:
           requests: {memory: 2560Mi}
           limits: {memory: 7Gi}
         config:
           files:
             store:
               backend: azure
               azure: {account: acmecmafiles, container: files}
       ```

       For another cloud, replace the value of `store`:

       * **Amazon S3:** `{backend: s3, s3: {bucket: <bucket>, region: <region>}}`
       * **Google Cloud Storage:** `{backend: gcs, gcs: {bucket: <bucket>}}`

    4. [Apply the change](https://platform.claude.com/docs/en/managed-agents/self-hosted/configuration-reference#apply-a-change-to-the-settings-file).

    5. Print the result of the store test that each server runs when it starts:

       ```bash
       kubectl -n cma-server logs -l anthropic.com/role=server --tail=-1 | grep 'file store'
       ```
  </Tab>

  <Tab title="Docker Compose">
    Set up the terminal where you run Compose commands:

    * Run `unset ANTHROPIC_BASE_URL ANTHROPIC_API_KEY ANTHROPIC_AUTH_TOKEN`. Otherwise, Compose passes their values to your server, which uses them for model calls.
    * If your stack uses extra Compose files, list every file in `COMPOSE_FILE`, including `docker-compose.yml` and any `docker-compose.override.yml`. For example, run `export COMPOSE_FILE=docker-compose.yml:docker-compose.egress.yml`.
    * If your stack has a custom project name, export it as `COMPOSE_PROJECT_NAME`.

    To store files in the stack’s `files` volume, follow these steps:

    1. Check that the host has 1 GiB of memory to spare.

    2. Add this setting to `compose.config.yaml`:

       ```yaml
       files:
         store: {backend: directory, directory: {path: /srv/files}}
       ```

    3. Stop your clients. From a separate terminal, check that no session is `running`. Then, wait 1 minute longer than `CMA_SANDBOX_MAX_IDLE` so that idle sandboxes save their memory store files. If you haven’t set that variable, wait 2 minutes.

    4. In your Compose terminal, restart the server and the sandbox service:

       ```bash
       docker compose stop sandbox
       docker compose up -d --force-recreate cma-server sandbox
       ```

    5. Print the result of the store test that your server runs when it starts:

       ```bash
       docker compose logs cma-server | grep 'file store'
       ```

    6. Check that `docker compose logs sandbox` shows `sessions get their files under /mnt/session`.

    After both checks pass, start your clients again. Repeat steps 3–6 whenever you change `files.store`. Running `docker compose down -v` deletes the `files` volume and every file in it.
  </Tab>
</Tabs>

If the store is ready, the log says `the file store works: the server wrote, read and deleted an object`. If it says `the file store failed its check`, that line’s `error` field gives the cause. If neither line appears, [read the logs](https://platform.claude.com/docs/en/managed-agents/self-hosted/troubleshooting#read-the-logs) to check that your server started.

## Turn on copying on Kubernetes

If your sandboxes run on Kubernetes, each sandbox pod needs an extra container to copy files in and out. The container adds 0.5 CPU and 128 MiB of memory to the pod’s limits.

<Warning>
  Before you turn on copying, build every sandbox image, including your own, with the scripts and `ant` version in your release’s archive. With an earlier image, new sandbox pods can’t run any session.
</Warning>

To add the container, follow these steps in the top directory of the archive for the release that you’re running:

<Steps>
  <Step title="Set the build variables">
    Set `$REGISTRY`, `$TAG`, and `$PLATFORM` as you did to [build the other images](https://platform.claude.com/docs/en/managed-agents/self-hosted/kubernetes#build-and-push-the-images).
  </Step>

  <Step title="Build the image">
    Build and push the container’s image:

    ```bash
    docker buildx build --platform "$PLATFORM" -f kubernetes/filesync/Dockerfile -t "$REGISTRY/cma-filesync:$TAG" --push .
    ```
  </Step>

  <Step title="Turn on copying in the values file">
    In each environment’s sandbox values file, set `sandbox.files.enabled` to `true`. Set `sandbox.workspace.size` high enough to hold a session’s attached files, outputs, and working directory.
  </Step>

  <Step title="Upgrade the sandbox chart">
    For each environment, run this command with its Helm release name, namespace, values files, and any `--set` options:

    ```bash
    helm upgrade cma kubernetes/chart --namespace cma -f cma-values.yaml --wait
    ```
  </Step>
</Steps>

Sessions that already have a sandbox don’t get copying, so start a new session to use it. At each upgrade, build the image again from the new archive, because sandbox pods can’t start without it.

## Upload a file

Clients [upload files](https://platform.claude.com/docs/en/managed-agents/files#uploading-files) as they do on the hosted service and add the `self-hosted-files-2026-12-09` beta. Your server returns a `400` error if a request uploads, lists, reads, downloads, or uses a file without that beta.

Send the beta only to your server, because the hosted service refuses it. How you send it depends on the client:

* **cURL:** Add it to the `anthropic-beta` header.
* **The SDK:** Pass it with each call instead of setting it once on the client. Session calls add the Managed Agents beta for you.
* **The `ant` CLI:** Pass it with `--beta`. On session commands, also pass `--beta managed-agents-2026-04-01`.

## Download an agent’s files

<Note>
  File events such as `session.files_synced` are in preview and subject to change. They require the `self-hosted-files-2026-12-09` beta in the `anthropic-beta` header.
</Note>

A session can go idle before your server has stored its outputs, and deleting a session deletes them. To download them all, [point your client at your server](https://platform.claude.com/docs/en/managed-agents/self-hosted/call-the-api#point-your-client-at-your-server) and follow these steps after the agent’s turn ends:

<Steps>
  <Step title="Wait for the outputs to sync">
    Your server sends a `session.files_synced` event when it finishes copying a turn’s outputs. Repeat this request until it returns that event instead of the last tool result. Set a time limit, such as 5 minutes, because the event doesn’t arrive if the turn changed no outputs.

    <CodeGroup>
      ```bash cURL
      # Repeat until the event's type is session.files_synced, for up to 5 minutes
      curl -sS --fail-with-body -G "$ANTHROPIC_BASE_URL/v1/sessions/sesn_local_011CZkZAtmR3yMPDzynEDxu7/events" \
        -H "x-api-key: $ANTHROPIC_API_KEY" \
        -H "anthropic-version: 2026-10-21" \
        -H "anthropic-beta: managed-agents-2026-04-01,self-hosted-files-2026-12-09" \
        -d "types[]=user.tool_result" \
        -d "types[]=session.files_synced" \
        -d "order=desc" \
        -d "limit=1"
      ```

      ```bash CLI
      # Repeat until the event's type is session.files_synced, for up to 5 minutes
      ant beta:sessions:events list --session-id sesn_local_011CZkZAtmR3yMPDzynEDxu7 \
        --type user.tool_result --type session.files_synced \
        --order desc --max-items 1 \
        --beta managed-agents-2026-04-01 \
        --beta self-hosted-files-2026-12-09
      ```

      ```python Python
      client = Anthropic()
      session_id = os.environ["SESSION_ID"]
      betas = ["managed-agents-2026-04-01", "self-hosted-files-2026-12-09"]
      # The SDK has no type for session.files_synced
      event_types: list = ["user.tool_result", "session.files_synced"]

      # Check every 5 seconds for up to 5 minutes
      for _ in range(60):
          events = client.beta.sessions.events.list(
              session_id, types=event_types, order="desc", limit=1, betas=betas
          )
          if events.data and events.data[0].type == "session.files_synced":
              print("Files synced")
              break
          time.sleep(5)
      ```

      ```typescript TypeScript
      const client = new Anthropic();
      const sessionId = process.env.SESSION_ID!;
      const betas = ["managed-agents-2026-04-01", "self-hosted-files-2026-12-09"];
      // The SDK has no type for session.files_synced
      const filesSynced =
        "session.files_synced" as Anthropic.Beta.Sessions.BetaManagedAgentsSessionEventType;

      // Check every 5 seconds for up to 5 minutes
      for (let attempt = 0; attempt < 60; attempt++) {
        const events = await client.beta.sessions.events.list(sessionId, {
          types: ["user.tool_result", filesSynced],
          order: "desc",
          limit: 1,
          betas
        });
        if (events.data[0]?.type === filesSynced) {
          console.log("Files synced");
          break;
        }
        await new Promise((resolve) => setTimeout(resolve, 5000));
      }
      ```

      ```csharp C#
      AnthropicClient client = new();
      var sessionId = Environment.GetEnvironmentVariable("SESSION_ID")!;
      string[] betas = ["managed-agents-2026-04-01", "self-hosted-files-2026-12-09"];

      // Check every 5 seconds for up to 5 minutes
      for (var attempt = 0; attempt < 60; attempt++)
      {
          var events = await client.Beta.Sessions.Events.List(sessionId, new()
          {
              Types = ["user.tool_result", "session.files_synced"],
              Order = "desc",
              Limit = 1,
              Betas = [.. betas],
          });
          if (events.Items is [var latest] && latest.Type.Raw() == "session.files_synced")
          {
              Console.WriteLine("Files synced");
              break;
          }
          await Task.Delay(TimeSpan.FromSeconds(5));
      }
      ```

      ```go Go
      client := anthropic.NewClient()
      ctx := context.Background()
      sessionID := os.Getenv("SESSION_ID")
      betas := []anthropic.AnthropicBeta{"managed-agents-2026-04-01", "self-hosted-files-2026-12-09"}

      // Check every 5 seconds for up to 5 minutes
      for range 60 {
      	events, err := client.Beta.Sessions.Events.List(ctx, sessionID, anthropic.BetaSessionEventListParams{
      		Types: []anthropic.BetaManagedAgentsSessionEventType{"user.tool_result", "session.files_synced"},
      		Order: anthropic.BetaSessionEventListParamsOrderDesc,
      		Limit: anthropic.Int(1),
      		Betas: betas,
      	})
      	if err != nil {
      		panic(err)
      	}
      	if len(events.Data) > 0 && events.Data[0].Type == "session.files_synced" {
      		fmt.Println("Files synced")
      		break
      	}
      	time.Sleep(5 * time.Second)
      }
      ```

      ```java Java
      import com.anthropic.models.beta.AnthropicBeta;
      import com.anthropic.models.beta.sessions.events.BetaManagedAgentsSessionEventType;
      import com.anthropic.models.beta.sessions.events.EventListParams;

      void main() throws Exception {
          AnthropicClient client = AnthropicOkHttpClient.fromEnv();
          var sessionId = System.getenv("SESSION_ID");
          var betas = List.of(
              AnthropicBeta.of("managed-agents-2026-04-01"),
              AnthropicBeta.of("self-hosted-files-2026-12-09")
          );

          // Check every 5 seconds for up to 5 minutes
          for (var attempt = 0; attempt < 60; attempt++) {
              var events = client.beta().sessions().events().list(sessionId, EventListParams.builder()
                  .addType(BetaManagedAgentsSessionEventType.USER_TOOL_RESULT)
                  .addType(BetaManagedAgentsSessionEventType.of("session.files_synced"))
                  .order(EventListParams.Order.DESC)
                  .limit(1)
                  .betas(betas)
                  .build()).data();
              if (!events.isEmpty() && events.getFirst().type().asString().equals("session.files_synced")) {
                  IO.println("Files synced");
                  break;
              }
              Thread.sleep(Duration.ofSeconds(5));
          }
      }
      ```

      ```php PHP
      $client = new Client();
      $sessionId = (string) getenv('SESSION_ID');
      $betas = ['managed-agents-2026-04-01', 'self-hosted-files-2026-12-09'];

      // Check every 5 seconds for up to 5 minutes
      for ($attempt = 0; $attempt < 60; $attempt++) {
          $events = $client->beta->sessions->events->list(
              $sessionId,
              types: ['user.tool_result', 'session.files_synced'],
              order: 'desc',
              limit: 1,
              betas: $betas,
          )->getItems();
          if ($events && $events[0]->type === 'session.files_synced') {
              echo "Files synced\n";
              break;
          }
          sleep(5);
      }
      ```

      ```ruby Ruby
      client = Anthropic::Client.new
      session_id = ENV.fetch("SESSION_ID")
      betas = ["managed-agents-2026-04-01", "self-hosted-files-2026-12-09"]

      # Check every 5 seconds for up to 5 minutes
      60.times do
        events = client.beta.sessions.events.list(
          session_id,
          types: ["user.tool_result", "session.files_synced"],
          order: :desc,
          limit: 1,
          betas:
        )
        # The SDK has no type for session.files_synced
        if events.data.first&.type.to_s == "session.files_synced"
          puts "Files synced"
          break
        end
        sleep 5
      end
      ```

      ```rust Rust
      let client = Client::from_env()?;
      let session_id = std::env::var("SESSION_ID")?;
      let betas = ["managed-agents-2026-04-01", "self-hosted-files-2026-12-09"];

      // Check every 5 seconds for up to 5 minutes
      for _ in 0..60 {
          let params = EventListParams::new(&session_id)
              .types([
                  BetaManagedAgentsSessionEventType::UserToolResult,
                  BetaManagedAgentsSessionEventType::from_raw("session.files_synced"),
              ])
              .order(BetaManagedAgentsListOrder::Desc)
              .limit(1)
              .betas(betas);
          let events = client.beta().sessions().events().list(params).await?;
          if let Some(event) = events.data.first()
              && event.kind() == "session.files_synced"
          {
              println!("Files synced");
              break;
          }
          tokio::time::sleep(Duration::from_secs(5)).await;
      }
      ```
    </CodeGroup>
  </Step>

  <Step title="Check for errors">
    [List the session’s events](https://platform.claude.com/docs/en/managed-agents/events-and-streaming#list-past-events) with the same two betas and the type `session.error`. These events report any outputs that your server couldn’t store.
  </Step>

  <Step title="List and download the files">
    The list also includes your own uploads, which you can’t download. File names can repeat, so save each output under its ID:

    <CodeGroup>
      ```bash cURL
      # List the session's files. If next_page isn't null, repeat with &page=<next_page>
      curl -sS --fail-with-body "$ANTHROPIC_BASE_URL/v1/files?scope_id=sesn_local_011CZkZAtmR3yMPDzynEDxu7" \
        -H "x-api-key: $ANTHROPIC_API_KEY" \
        -H "anthropic-version: 2026-10-21" \
        -H "anthropic-beta: managed-agents-2026-04-01,self-hosted-files-2026-12-09"

      # Repeat for each downloadable file, with its ID
      curl -fsS "$ANTHROPIC_BASE_URL/v1/files/file_local_011CfRCGw1uK5pYh3mVb8TqD/content" \
        -H "x-api-key: $ANTHROPIC_API_KEY" \
        -H "anthropic-version: 2026-10-21" \
        -H "anthropic-beta: managed-agents-2026-04-01,self-hosted-files-2026-12-09" \
        -o file_local_011CfRCGw1uK5pYh3mVb8TqD
      ```

      ```bash CLI
      # List the session's files
      ant beta:files list --scope-id sesn_local_011CZkZAtmR3yMPDzynEDxu7 \
        --beta managed-agents-2026-04-01 \
        --beta self-hosted-files-2026-12-09

      # Repeat for each downloadable file, with its ID
      ant beta:files download --file-id file_local_011CfRCGw1uK5pYh3mVb8TqD \
        --output file_local_011CfRCGw1uK5pYh3mVb8TqD \
        --beta managed-agents-2026-04-01 \
        --beta self-hosted-files-2026-12-09
      ```

      ```python Python
      client = Anthropic()
      session_id = os.environ["SESSION_ID"]
      betas = ["managed-agents-2026-04-01", "self-hosted-files-2026-12-09"]

      for file in client.beta.files.list(scope_id=session_id, betas=betas):
          if file.downloadable:
              with client.beta.files.with_streaming_response.download(
                  file.id, betas=betas
              ) as content:
                  content.stream_to_file(file.id)
              print(f"Saved {file.filename} as {file.id}")
      ```

      ```typescript TypeScript
      import { writeFile } from "node:fs/promises";

      const client = new Anthropic();
      const sessionId = process.env.SESSION_ID!;
      const betas = ["managed-agents-2026-04-01", "self-hosted-files-2026-12-09"];

      for await (const file of client.beta.files.list({ scope_id: sessionId, betas })) {
        if (file.downloadable) {
          const content = await client.beta.files.download(file.id, { betas });
          await writeFile(file.id, content.body!);
          console.log(`Saved ${file.filename} as ${file.id}`);
        }
      }
      ```

      ```csharp C#
      AnthropicClient client = new();
      var sessionId = Environment.GetEnvironmentVariable("SESSION_ID")!;
      string[] betas = ["managed-agents-2026-04-01", "self-hosted-files-2026-12-09"];

      var files = await client.Beta.Files.List(new() { ScopeID = sessionId, Betas = [.. betas] });
      await foreach (var file in files.Paginate())
      {
          if (file.Downloadable is true)
          {
              using var content = await client.Beta.Files.Download(file.ID, new() { Betas = [.. betas] });
              await using var output = File.Create(file.ID);
              await (await content.ReadAsStream()).CopyToAsync(output);
              Console.WriteLine($"Saved {file.Filename} as {file.ID}");
          }
      }
      ```

      ```go Go
      client := anthropic.NewClient()
      ctx := context.Background()
      sessionID := os.Getenv("SESSION_ID")
      betas := []anthropic.AnthropicBeta{"managed-agents-2026-04-01", "self-hosted-files-2026-12-09"}

      files := client.Beta.Files.ListAutoPaging(ctx, anthropic.BetaFileListParams{
      	ScopeID: anthropic.String(sessionID),
      	Betas:   betas,
      })
      for file := range files.All() {
      	if !file.Downloadable {
      		continue
      	}
      	resp, err := client.Beta.Files.Download(ctx, file.ID, anthropic.BetaFileDownloadParams{Betas: betas})
      	if err != nil {
      		panic(err)
      	}
      	out, err := os.Create(file.ID)
      	if err != nil {
      		panic(err)
      	}
      	if _, err := io.Copy(out, resp.Body); err != nil {
      		panic(err)
      	}
      	resp.Body.Close()
      	out.Close()
      	fmt.Printf("Saved %s as %s\n", file.Filename, file.ID)
      }
      if err := files.Err(); err != nil {
      	panic(err)
      }
      ```

      ```java Java
      import com.anthropic.models.beta.AnthropicBeta;
      import com.anthropic.models.beta.files.FileDownloadParams;
      import com.anthropic.models.beta.files.FileListParams;

      void main() throws Exception {
          AnthropicClient client = AnthropicOkHttpClient.fromEnv();
          var sessionId = System.getenv("SESSION_ID");
          var betas = List.of(
              AnthropicBeta.of("managed-agents-2026-04-01"),
              AnthropicBeta.of("self-hosted-files-2026-12-09")
          );

          var files = client.beta().files().list(FileListParams.builder()
              .scopeId(sessionId)
              .betas(betas)
              .build());
          for (var file : files.autoPager()) {
              if (file.downloadable().orElse(false)) {
                  var params = FileDownloadParams.builder()
                      .betas(betas)
                      .build();
                  try (var content = client.beta().files().download(file.id(), params)) {
                      Files.copy(content.body(), Path.of(file.id()), StandardCopyOption.REPLACE_EXISTING);
                  }
                  IO.println("Saved " + file.filename() + " as " + file.id());
              }
          }
      }
      ```

      ```php PHP
      $client = new Client();
      $sessionId = (string) getenv('SESSION_ID');
      $betas = ['managed-agents-2026-04-01', 'self-hosted-files-2026-12-09'];

      $files = $client->beta->files->list(scopeID: $sessionId, betas: $betas);
      foreach ($files->pagingEachItem() as $file) {
          if ($file->downloadable) {
              $content = $client->beta->files->download($file->id, betas: $betas);
              file_put_contents($file->id, $content);
              echo "Saved {$file->filename} as {$file->id}\n";
          }
      }
      ```

      ```ruby Ruby
      client = Anthropic::Client.new
      session_id = ENV.fetch("SESSION_ID")
      betas = ["managed-agents-2026-04-01", "self-hosted-files-2026-12-09"]

      client.beta.files.list(scope_id: session_id, betas:).auto_paging_each do |file|
        if file.downloadable
          content = client.beta.files.download(file.id, betas:)
          IO.copy_stream(content, file.id)
          puts "Saved #{file.filename} as #{file.id}"
        end
      end
      ```

      ```rust Rust
      let client = Client::from_env()?;
      let session_id = std::env::var("SESSION_ID")?;
      let betas = ["managed-agents-2026-04-01", "self-hosted-files-2026-12-09"];

      let params = FileListParams::new().scope_id(&session_id).betas(betas);
      let mut files = client.beta().files().list(params).auto_pager();
      while let Some(file) = files.try_next().await? {
          if file.downloadable == Some(true) {
              let params = FileDownloadParams::new(&file.id).betas(betas);
              let content = client.beta().files().download(params).await?;
              content.save_to(&file.id).await?;
              println!("Saved {} as {}", file.filename, file.id);
          }
      }
      ```
    </CodeGroup>
  </Step>
</Steps>

If the wait reached its time limit, your server might still be copying outputs. Check that you have every file before you delete the session.

## Considerations

* **If you use a bucket on Docker Compose, it needs its own credential:** [Pass the server a credential](https://platform.claude.com/docs/en/managed-agents/self-hosted/configuration-reference#pass-a-credential-to-the-compose-stack) instead of using the host’s cloud role. Code in a session could take that role and reach every file.
* **Access depends on the role:** Administrators and the server API key reach every file. People with the `developer` or `user` role reach only their own uploads and the files of sessions that they can read. If you use [your own authorization service](https://platform.claude.com/docs/en/managed-agents/self-hosted/upgrade/special-cases#authorization-service), it needs rules for the `file:` actions, such as `file:get` and `file:attach`.
* **Files stay in their first store:** If you change stores, keep the earlier one. Your server can still read an earlier bucket that it has access to. Files in an earlier directory return a `500` error until you change back.
* **Proxies must allow large, slow uploads:** For `POST /v1/files`, allow 500 MB bodies and 50-minute requests. Turn off buffering and set an idle timeout longer than 10 minutes.

## Next steps

<CardGroup cols={2}>
  <Card title="Call the API on a self-hosted server" icon="code" href="https://platform.claude.com/docs/en/managed-agents/self-hosted/call-the-api">
    Start a session and send it a message.
  </Card>
</CardGroup>