---
title: Git repositories for self-hosted Claude Managed Agents
url: https://platform.claude.com/docs/en/managed-agents/self-hosted/git-repositories
description: Choose which Git hosts your agents can clone from and which branches they can push to.
---

<Note>
  To request access to self-hosted Claude Managed Agents, contact your Anthropic account team. If you belong to a Claude Console organization that already has access, [sign in to the Claude Console](https://platform.claude.com) and switch to that organization. Then reload this page.
</Note>

A session can start with your Git repository cloned in its sandbox, so the agent can read your code and push changes. Your self-hosted Claude Managed Agents server relays the Git traffic and adds your access token on the way, so the token never enters the sandbox. Sessions can use only the Git hosts that you allow.

## When to use Git repositories

Use Git repositories when you:

* Want an agent to review your code or answer questions about it
* Want an agent’s changes on a branch that your team can review

For files that aren’t in a repository, [move data in and out of a session](https://platform.claude.com/docs/en/managed-agents/self-hosted/sandbox-files#move-data) instead.

## Allow a Git host

<Warning>
  Agents can force push to any branch that you allow, which can erase its history. Only your Git host can block a force push, so protect important branches there.
</Warning>

To let agents clone from and push to GitHub or another Git host, follow these steps:

1. In your [settings file](https://platform.claude.com/docs/en/managed-agents/self-hosted/configuration-reference#where-settings-go), list the host and the branches that agents can push to:

   ```yaml
   git:
     allowed_hostnames:
       - github.com
     allowed_push_refs:
       - refs/heads/agent/
   ```

   An entry that ends in `/` covers every branch under it, so this example allows `agent/fix-tests` but not `main`. For read-only access, leave out `allowed_push_refs`.

2. If the hostname resolves to a private address and you control its DNS records, also add it to `git.private_hostnames` without a port. If someone else controls them, use the host’s IP address in step 1 and in repository URLs.

3. If the host uses a private certificate authority, [trust that authority](https://platform.claude.com/docs/en/managed-agents/self-hosted/mcp-servers#private-certificate-authority).

4. [Apply the change](https://platform.claude.com/docs/en/managed-agents/self-hosted/configuration-reference#apply-a-change-to-the-settings-file).

## Attach a repository to a session

<Warning>
  Anyone who can commit to a repository can instruct the agent through the skills in its `.claude/skills` directory. Check who can commit before you attach it.
</Warning>

When you create a session, add a `github_repository` resource with the repository’s HTTPS URL and an access token. Use this resource type for any Git host. The requests in [Accessing GitHub](https://platform.claude.com/docs/en/managed-agents/github), including token rotation, work on your server.

In your prompt, tell the agent which branch to push to. Your server names the allowed branches to the agent only after it refuses a push.

Your server doesn’t refresh a session’s clone, so tell the agent to fetch newer commits.

## Confirm a push

Check the branch on your Git host before you treat an agent’s work as saved. Your server’s `git push ref` log line can show an `outcome` of `ok` for a push that the host rejected.

## Considerations

* **Agents can always read a repository’s skills:** Setting `git.repository_skills` to `false` only stops your server from pointing agents to them.
* **Your server connects to the Git host directly:** Git traffic doesn’t use `HTTPS_PROXY`, so your network must allow the connection.
* **Some Git features aren’t available:** Agents can’t use SSH or Git LFS, push tags, or delete branches. Check your repositories against the [Git settings and limits](https://platform.claude.com/docs/en/managed-agents/self-hosted/configuration-reference#git-repositories).

## Next steps

<CardGroup cols={2}>
  <Card title="Accessing GitHub" icon="github-logo" href="https://platform.claude.com/docs/en/managed-agents/github">
    Attach repositories and rotate tokens from your client.
  </Card>

  <Card title="Self-hosted Claude Managed Agents troubleshooting" icon="tool" href="https://platform.claude.com/docs/en/managed-agents/self-hosted/troubleshooting#repository-missing">
    Find out why a repository is missing from the sandbox.
  </Card>
</CardGroup>