---
title: MCP servers for self-hosted Claude Managed Agents
url: https://platform.claude.com/docs/en/managed-agents/self-hosted/mcp-servers
description: Choose which MCP servers your agents can connect to, including MCP servers on your private network.
---

<Note>
  To request access to self-hosted Claude Managed Agents, contact your Anthropic account team. If you belong to a Claude Console organization that already has access, [sign in to the Claude Console](https://platform.claude.com) and switch to that organization. Then reload this page.
</Note>

Model Context Protocol (MCP) servers give agents tools for working in other systems, such as an issue tracker. Your self-hosted Claude Managed Agents server connects to them from inside your network, so agents can use internal tools without an [MCP tunnel](https://platform.claude.com/docs/en/agents-and-tools/mcp-tunnels/overview). It connects only to hosts on your allowlist, which starts empty.

## When to use MCP servers

Use MCP servers when you:

* Want agents to read or update data in a service that your team uses
* Have internal tools that are reachable only from your network

## Allow an MCP server

To give an agent an MCP server’s tools, allow the host before you save the agent:

1. In your [settings file](https://platform.claude.com/docs/en/managed-agents/self-hosted/configuration-reference#where-settings-go), add the MCP server’s exact hostname. A hostname doesn’t cover its subdomains. If the file already has an `mcp` section, edit that one.

   ```yaml
   mcp:
     allowed_hostnames:
       - mcp.example.com
   ```

2. If the host runs other services, add the port to the entry, as in `mcp.example.com:443`. Without a port, anyone who can save an agent can point it at any port on that host.

3. [Apply the change](https://platform.claude.com/docs/en/managed-agents/self-hosted/configuration-reference#apply-a-change-to-the-settings-file).

4. Add the MCP server’s URL to the agent with the [MCP connector](https://platform.claude.com/docs/en/managed-agents/mcp-connector). The URL must use HTTPS unless the host is a loopback address.

If the host isn’t on the allowlist, saving the agent returns a `400` error with `MCP server URL host "{host}" is not allowed`.

## Reach a private address

By default, your server connects to an allowed hostname only at a public address. If the name resolves only to private addresses, you can save the agent, but its [MCP tools are missing](https://platform.claude.com/docs/en/managed-agents/self-hosted/troubleshooting#mcp-tools-missing).

### Trust a private certificate authority

If your own certificate authority signed the host’s certificate, save the authority’s certificate as `ca.pem` and give it to your server first. Then, allow the host and apply that change.

<Tabs>
  <Tab title="Kubernetes">
    If your server values file already sets `server.trustedCA.configMapName`, add the certificate to that ConfigMap’s `ca.pem`. Otherwise, set that value to `cma-trusted-ca` and create the ConfigMap:

    ```bash
    kubectl -n cma-server create configmap cma-trusted-ca --from-file=ca.pem
    ```
  </Tab>

  <Tab title="Docker Compose">
    If `.env` already sets `SSL_CERT_FILE`, add the certificate to the file that it names. Otherwise, mount the certificate in your server’s container:

    1. Put `ca.pem` beside `docker-compose.yml` and run `chmod go+r ca.pem`.
    2. In `docker-compose.yml`, uncomment the mount to `/etc/cma-server/ca.pem`. If the `cma-server` service has its own `volumes:` list, add the mount there too.
    3. In `.env`, set `SSL_CERT_FILE=/etc/cma-server/ca.pem`.
    4. In a terminal with no `ANTHROPIC_`, `CMA_`, `SSL_CERT_`, or proxy variables set, run `docker compose up -d --force-recreate cma-server`. Use the same `COMPOSE_FILE` value or `-f` options that started the stack.
  </Tab>
</Tabs>

### Allow a private hostname

Use a hostname when it resolves to an address in `10.0.0.0/8`, `172.16.0.0/12`, or `192.168.0.0/16`.

<Warning>
  List a hostname as private only if you control its DNS records. Whoever controls them can point your server at other private addresses in your network.
</Warning>

Add the hostname to `mcp.allowed_hostnames` and, without a port, to `mcp.private_hostnames`:

```yaml
mcp:
  allowed_hostnames:
    - mcp.internal.example.com
  private_hostnames:
    - mcp.internal.example.com
```

Then, [apply the change](https://platform.claude.com/docs/en/managed-agents/self-hosted/configuration-reference#apply-a-change-to-the-settings-file).

### Allow a private IP address

Use an IP address when the MCP server is in another address range or you don’t control its DNS records. List the address only if you trust your other allowed MCP servers, because they can redirect requests to it.

Add the address to `mcp.allowed_hostnames`, apply the change, and use the address in the agent’s MCP server URL. The MCP server’s certificate must include the address.

## Use OAuth credentials

If an MCP server uses OAuth, store its tokens in an `mcp_oauth` [vault credential](https://platform.claude.com/docs/en/managed-agents/vaults). Your server needs the following to store and refresh them:

* **Encrypted storage:** Your server refuses the credential unless it has an encryption key or a [secret manager](https://platform.claude.com/docs/en/managed-agents/self-hosted/agent-identity#secret-manager). The Kubernetes and Docker Compose installs set the encryption key.
* **Access to the token endpoint:** Add the token endpoint’s exact hostname to `mcp.allowed_hostnames`. Otherwise, your server can’t refresh the access token, and the agent loses access when it expires.

## Considerations

* **Responses over 8 MiB are refused:** The model reads an error instead of the tool’s result.
* **Long results are shortened:** Your server stores up to 8 MiB, but the model might read only part of it. To store less, lower `mcp.max_result_bytes` in the [MCP server settings](https://platform.claude.com/docs/en/managed-agents/self-hosted/configuration-reference#mcp-servers).

## Next steps

<CardGroup cols={2}>
  <Card title="Authenticate with vaults" icon="lock" href="https://platform.claude.com/docs/en/managed-agents/vaults">
    Store the credentials that your MCP servers require.
  </Card>
</CardGroup>