---
title: Scheduled deployments for self-hosted Claude Managed Agents
url: https://platform.claude.com/docs/en/managed-agents/self-hosted/scheduled-deployments
description: Check that scheduled runs start on your server, see whose access they use, and stop the runs of someone who leaves.
---

<Note>
  To request access to self-hosted Claude Managed Agents, contact your Anthropic account team. If you belong to a Claude Console organization that already has access, [sign in to the Claude Console](https://platform.claude.com) and switch to that organization. Then reload this page.
</Note>

A scheduled deployment runs an agent at set times, so recurring work happens without anyone starting it. For each run, your self-hosted Claude Managed Agents server starts a new session.

## When to use scheduled deployments

Use scheduled deployments when you:

* Have work that repeats, such as a nightly report
* Want agents to run on a schedule without maintaining a scheduler of your own

If your own authorization service replaces the built-in roles, scheduled deployments aren’t available, and existing ones stop running without an alert. Have a scheduler such as cron [start each session](https://platform.claude.com/docs/en/managed-agents/self-hosted/call-the-api#start-a-session) instead.

## Create a scheduled deployment

<Warning>
  Your server doesn’t archive the sessions of finished runs. On Kubernetes, each one keeps a 10 GiB volume unless you change `sandbox.workspace.size`. At 10 GiB, an hourly schedule adds 240 GiB a day until you [free the sessions’ volumes](https://platform.claude.com/docs/en/managed-agents/self-hosted/kubernetes#free-a-sessions-volume).
</Warning>

[Point your client at your server](https://platform.claude.com/docs/en/managed-agents/self-hosted/call-the-api#point-your-client-at-your-server) and then [create a scheduled deployment](https://platform.claude.com/docs/en/managed-agents/scheduled-deployments#create-a-scheduled-deployment) as you would on the hosted service. Your server accepts only user messages as initial events and only memory stores as resources. A scheduled deployment therefore can’t use a repository or an uploaded file.

The credential that you create a scheduled deployment with determines what its runs can access:

* **A person’s sign-in:** Runs act as that person with the default access of the `user` role, even if the person is an administrator. If the runs need another person’s subagent, skill, or memory store, your server saves the scheduled deployment but refuses every run.
* **The server API key:** Runs have an administrator’s access, and they continue after you replace the key.

Only the creator can update a scheduled deployment, unpause it, or run it manually. An administrator can read, pause, or archive anyone’s.

## Check that runs start

When something that a schedule uses is archived or missing, such as a vault, your server refuses the run and pauses the schedule. With the server API key, [list the runs that have errors](https://platform.claude.com/docs/en/managed-agents/scheduled-deployments#deployment-runs). Use each error to [fix a scheduled deployment that stops starting sessions](https://platform.claude.com/docs/en/managed-agents/self-hosted/troubleshooting#scheduled-runs-fail).

To get an alert when a scheduled run starts no session, first [send your server’s metrics](https://platform.claude.com/docs/en/managed-agents/self-hosted-data-and-access#where-the-log-traces-and-metrics-go) to Prometheus. Then, load the `CMAScheduledRunsMissed` rule from `monitoring/prometheus-alerts.yaml` in your release’s archive. When the alert fires, look for `deployment_id` in the server’s log to find the scheduled deployment.

A run counts as a success as soon as its session starts, even if a model call then fails. To confirm that the agent finished the work, read the session history.

## Stop the runs of someone who leaves

When a person leaves or loses their role, their scheduled deployments keep starting sessions in their name. To stop the runs permanently, follow these steps as an administrator:

1. In your identity provider, look up the person’s subject. It’s their `sub` claim unless you [set `subject_claim`](https://platform.claude.com/docs/en/managed-agents/self-hosted/configuration-reference#issuer-entries) to another.
2. [List scheduled deployments](https://platform.claude.com/docs/en/api/beta/deployments) with the percent-encoded subject in the `created_by_ids[]` query parameter. Send both the `managed-agents-2026-04-01` and `self-hosted-2026-12-01` betas, or your server lists everyone’s.
3. Check that each result names the person as its creator.
4. [Archive each scheduled deployment](https://platform.claude.com/docs/en/managed-agents/scheduled-deployments#managing-deployment-lifecycle) that the person created.

If the person also had the server API key, review the scheduled deployments created with that key. To list them, use `server` as the subject.

## Late and skipped runs

A run can start late or not at all in these situations:

| Situation | What happens |
| ----- | ----- |
| Every server is busy | The run waits up to 30 minutes so that people’s messages go first, and then it starts. A schedule that comes due several times meanwhile runs once. |
| The run meets a temporary error, such as a rate limit | Your server retries every 2 minutes for up to an hour. A schedule that runs more often than hourly gets no retries. |
| Every server is down | After the outage, only the latest missed run starts, and only if it’s less than an hour late. |

To find skipped runs, search the server’s log for `skipped a deployment's scheduled runs`. If busy servers often delay runs, add a server or raise `scheduler.max_concurrent_turns`.

## Considerations

* **A run can stop to wait for a person:** A wait for approval can hold a worker for an hour. Give the agent tools that need no approval and say in the run’s first message that nobody is there to answer questions.
* **Restoring a backup can restart schedules:** A restore undoes later pauses and archives, so [pause the restored schedules](https://platform.claude.com/docs/en/managed-agents/self-hosted/restore-a-backup#schedules-and-workflows) before you start a server.

## Next steps

<CardGroup cols={2}>
  <Card title="Scheduled deployments" icon="arrows-clockwise" href="https://platform.claude.com/docs/en/managed-agents/scheduled-deployments">
    Write a schedule, set a budget on each run, and start a run manually.
  </Card>
</CardGroup>