---
title: Agent identity and credentials
url: https://platform.claude.com/docs/en/managed-agents/self-hosted/agent-identity
description: Have your self-hosted Claude Managed Agents server sign a short-lived token that names each agent, keep vault credentials in your secret manager, and keep secrets out of sandboxes with the egress gateway.
---

<Note>
  To request access to self-hosted Claude Managed Agents, contact your Anthropic account team. If you belong to a Claude Console organization that already has access, [sign in to the Claude Console](https://platform.claude.com) and switch to that organization. Then reload this page.
</Note>

This page shows how to let the systems outside your server trust an agent, and where to keep the credentials that your agents use:

* [Agent identity](https://platform.claude.com/docs/en/managed-agents/self-hosted/agent-identity#agent-identity): Let an MCP server or gateway give each agent its own access. The server signs a short-lived token that names the agent.
* [Secret manager](https://platform.claude.com/docs/en/managed-agents/self-hosted/agent-identity#secret-manager): The server keeps vault credentials in AWS Secrets Manager, Google Cloud Secret Manager, HashiCorp Vault, or Azure Key Vault.
* [Environment variable credentials](https://platform.claude.com/docs/en/managed-agents/self-hosted/agent-identity#environment-variable-credentials): Let an agent’s commands call a service while the sandbox holds only a placeholder. The egress gateway puts the real value into the agent’s requests.

## Agent identity

Your server can sign a short-lived JSON Web Token (JWT) that names an agent, and send it with that agent’s MCP calls. The receiver, an MCP server or gateway, checks the token against public keys that you publish, and can then give each agent its own access. Have the receiver [accept an agent’s tokens](https://platform.claude.com/docs/en/managed-agents/self-hosted/agent-identity#what-the-receiver-checks) before the agent [starts to send them](https://platform.claude.com/docs/en/managed-agents/self-hosted/agent-identity#send-the-token-to-an-mcp-server), or the agent’s calls can fail.

### Set up the issuer

Repeating steps 2 and 3 can overwrite your key and publish another, and receivers then refuse your servers’ tokens.

1. **Choose the issuer URL.** You publish your public keys at this URL in step 3, and receivers fetch them from it. A static web host works. Don’t use your server’s address, because the server doesn’t serve the keys at the paths that receivers fetch. Use an `https://` URL with no path or trailing slash, on a hostname that you can keep.

2. **Create the signing key.** Run these commands at the top of the extracted archive:

   ```bash
   mkdir -m 700 agent-identity
   openssl genpkey -algorithm RSA -pkeyopt rsa_keygen_bits:2048 -out agent-identity/signing-key.pem
   ```

3. **Publish the public keys.** This command writes them to `issuer-files/.well-known/`. Serve `issuer-files` at the root of the issuer’s hostname, with the content type `application/json`.

   ```bash
   CMA_AGENT_IDENTITY__ISSUER=https://agents.example.com \
   CMA_AGENT_IDENTITY__KEY_FILE=./agent-identity/signing-key.pem \
     ./cma-server export-issuer -out issuer-files
   ```

4. **Give the server the key.**

   <Tabs>
     <Tab title="Docker Compose">
       1. If the archive has a `compose` directory, move the key’s directory into it: `mv agent-identity compose/agent-identity`.
       2. In `docker-compose.yml`, delete the `volumes: *server_mounts` line of the `cma-server` service, and uncomment the `volumes:` block below it. If you changed the `x-server-mounts` list, make the same change in that block, because the `cma-server` service no longer reads the list.
       3. In the directory that holds `agent-identity`, run `sudo chown -R root:root agent-identity`, unless you use Docker Desktop on macOS or rootless Docker.
     </Tab>

     <Tab title="Kubernetes">
       Run `kubectl -n cma-server create secret generic cma-agent-identity --from-file=agent-identity/signing-key.pem`. Then set `server.agentIdentity.secretName` to `cma-agent-identity` in the server chart’s values file.
     </Tab>
   </Tabs>

5. **Change the [settings file](https://platform.claude.com/docs/en/managed-agents/self-hosted/configuration-reference#where-settings-go).** List the receiver’s hostname in [`mcp.allowed_hostnames`](https://platform.claude.com/docs/en/managed-agents/self-hosted/mcp-servers#allow-an-mcp-server), and add this section:

   ```yaml
   agent_identity:
     issuer: https://agents.example.com
     key_file: /run/cma-server/agent-identity/signing-key.pem
     direct:
       audiences:
         - audience: https://mcp-gateway.example.com
           urls:
             - https://mcp-gateway.example.com
   ```

   Each `audience` names one receiver, as an `https://` URL. Its `urls` are the URL prefixes of the MCP servers that can receive a token for it.

6. **Restart the server.** In the Compose stack, run `docker compose up -d` from the Compose file’s directory instead of a restart.

   On Kubernetes, or after a change to the settings or key files alone, follow [Apply a change to the settings file](https://platform.claude.com/docs/en/managed-agents/self-hosted/configuration-reference#apply-a-change-to-the-settings-file) instead.

To change the key later, keep to these rules:

* **A planned change:** Publish the new key, and wait until every receiver has it before your servers sign with it. Keep the old one published until its tokens expire (see [`published_key_files`](https://platform.claude.com/docs/en/managed-agents/self-hosted/configuration-reference#agent-identity)).
* **A leak:** Right away, publish a key set that holds only a new key, clear your web host’s cache, and [restart every server](https://platform.claude.com/docs/en/managed-agents/self-hosted/configuration-reference#apply-a-change-to-the-settings-file) with the new key. Keep the leaked key out of `published_key_files`, and check that each server logs the new key’s ID as `signing_key_id`.
* **Receivers after a leak:** They accept the leaked key until they get the new set, so have each owner fetch or paste that set now. Have the owner confirm that every instance dropped the leaked key and then revoke each session or credential issued for your tokens.
* **A rollback after a change or leak:** When you [roll back an upgrade](https://platform.claude.com/docs/en/managed-agents/self-hosted/roll-back), the old release starts from its old values files or Compose directory. If they hold or name an earlier key, first replace it with the key in use and its files. In that case, also match `published_key_files` to the settings in use, because the old list can return a leaked key to your key set.

With [workload authorization grants](https://platform.claude.com/docs/en/managed-agents/self-hosted/workload-authorization-grants), each authorization server counts as a receiver in a planned key change or leak. So does the client registration for each [`client_id` setting](https://platform.claude.com/docs/en/managed-agents/self-hosted/configuration-reference#workload-authorization-grant-settings). Send every authorization server’s administrator each key set that you publish. For a leak, see [If the signing key leaks](https://platform.claude.com/docs/en/managed-agents/self-hosted/workload-authorization-grants#if-the-signing-key-leaks).

To keep the private key out of files, use `key_secret` (your [secret manager](https://platform.claude.com/docs/en/managed-agents/self-hosted/agent-identity#secret-manager)) or `kms_key` (AWS KMS or Google Cloud KMS). [Configuration reference](https://platform.claude.com/docs/en/managed-agents/self-hosted/configuration-reference#agent-identity) describes both settings.

### Send the token to an MCP server

Whoever holds a token can act as the agent at its audience until the token expires. So send tokens only to MCP servers whose operator you trust. The `urls` in step 5 of [Set up the issuer](https://platform.claude.com/docs/en/managed-agents/self-hosted/agent-identity#set-up-the-issuer) limit where your server sends a token.

[MCP connector](https://platform.claude.com/docs/en/managed-agents/mcp-connector) describes the fields of an agent’s MCP server entry. Add an `auth` field to that entry:

```yaml
mcp_servers:
  - type: url
    name: tickets
    url: https://mcp-gateway.example.com/tickets
    auth:
      type: agent_token
      audience: https://mcp-gateway.example.com
```

For each tool listing or tool call, your server signs a new token. It sends the token as `Authorization: Bearer <token>` in place of a vault credential.

To send both the token and a [vault credential](https://platform.claude.com/docs/en/managed-agents/vaults), replace the `auth` field with an `agent_token_header` field:

```yaml
mcp_servers:
  - type: url
    name: tickets
    url: https://mcp-gateway.example.com/tickets
    agent_token_header:
      audience: https://mcp-gateway.example.com
```

The vault credential goes in the `Authorization` header, as it does for an entry with neither field. The token goes in an `Agent-Identity-Token` header, with no `Bearer` prefix.

With either field, your Managed Agents server doesn’t give the token to the model or to the worker that runs the agent’s shell and file tools. If the MCP server repeats the token in an answer, your Managed Agents server replaces it with `[agent token removed]`. That has two limits:

* **The token:** It covers only a simple echo of the token, such as in an MCP tool’s error message. An MCP server can still write the token into a tool result, cut into pieces or encoded another way. The model reads that result, and so can anyone who can read the session’s events, the worker included.
* **Vault secrets:** A secret stored in a vault isn’t removed from a tool result, even for a simple echo.

The SDK doesn’t have the `auth` and `agent_token_header` fields. In SDK code, add the field to the MCP server entry as an extra field, or send the request as plain JSON.

These pages show how to send extra fields:

[Python SDK](https://platform.claude.com/docs/en/cli-sdks-libraries/sdks/python#undocumented-request-params) · [TypeScript SDK](https://platform.claude.com/docs/en/cli-sdks-libraries/sdks/typescript#undocumented-request-params) · [Go SDK](https://platform.claude.com/docs/en/cli-sdks-libraries/sdks/go#request-fields) · [Java SDK](https://platform.claude.com/docs/en/cli-sdks-libraries/sdks/java#undocumented-parameters) · [PHP SDK](https://platform.claude.com/docs/en/cli-sdks-libraries/sdks/php#undocumented-request-parameters) · [Ruby SDK](https://platform.claude.com/docs/en/cli-sdks-libraries/sdks/ruby#undocumented-request-params)

Some of those pages show extra fields only at the top level of a request, not inside a list entry. In that case, make `mcp_servers` itself the extra field. Send the whole list that way, with `auth` or `agent_token_header` in its entry.

To stop an agent’s tokens, remove the entry from the agent, or archive the agent. A token already sent stays valid until its `exp`, at most 5 minutes by default.

### What the receiver checks

Have the receiver accept a request only if all of these hold:

* The signature verifies under a key in your key set, `<issuer>/.well-known/jwks.json`. The right key is the one whose ID matches `kid` in the token’s header. For an RSA key, the algorithm is `RS256`.
* `iss` equals your issuer URL, and `aud` equals the receiver’s audience.
* `exp` is in the future, and `iat` is not in the future.
* `typ` in the token’s header is `agent+jwt`, and `token_use` is `agent`.
* An access rule allows `agent_id`, because any agent’s author can ask for a token for the receiver’s audience. Subagents need rules for their own IDs.

If your server sets [`jwks_uri`](https://platform.claude.com/docs/en/managed-agents/self-hosted/configuration-reference#agent-identity), the key set is at that URL instead.

Then apply these rules:

* Base each agent’s access rules on the `agent_id` claim, the agent’s ID in the API.
* Accept a repeated `jti`, because one listing or call can take several requests with the same token.
* Have a gateway call each tool with its own credential, and never pass the token on.

With [single sign-on](https://platform.claude.com/docs/en/managed-agents/self-hosted/configure#single-sign-on), the token of a tool call can also name the caller that created the session, in the `actor_sub` and `actor_iss` claims. `actor_sub` doesn’t mean that the caller approved the call. The model chooses each call.

Tokens such as these can lack `actor_sub`:

* The token of a tool listing
* The token of a subagent’s call
* Every token of a session that the server API key created

If a rule depends on the caller, refuse a tool call that has no `actor_sub`.

### Test the MCP gateway

The `check-gateway` command sends an MCP gateway valid and invalid tokens. Give the command a settings file of its own, here `check-gateway.yaml`:

1. Copy into the file only the `mcp` and `agent_identity` sections of the server’s settings, and `limits.mcp_call_timeout` if the server sets it.
2. In the copy, change `key_file` to the key’s path on the machine where you run the command, such as `./agent-identity/signing-key.pem`. If you moved the directory into `compose`, that’s `./compose/agent-identity/signing-key.pem`.

For `-agent`, give the ID of an agent that the gateway allows. If root owns the key, use `sudo`.

```bash
./cma-server check-gateway -config check-gateway.yaml -agent agent_011CYm1BLqPXpQRk5khsSXrs \
  -url https://mcp-gateway.example.com/tickets
```

The command prints one line for each request that it sends, with the gateway’s answer. A run that passes then prints a line that starts with `check-gateway: PASS`, and exits with code `0`. A run that fails says what went wrong, on a line that starts with `check-gateway:`, and exits with code `1`.

#### Test the `Agent-Identity-Token` header

Each run tests one header, `Authorization` by default. To test `Agent-Identity-Token` instead, add `-agent-token-header`.

The command sends no [vault credential](https://platform.claude.com/docs/en/managed-agents/vaults). If a receiver requires that credential to list tools, the command always fails, so test that receiver in a session. Neither the command nor a session shows that the receiver rejects a vault credential sent without a token, so have its owner confirm that.

## Secret manager

By default, the server stores the secrets of [vault credentials](https://platform.claude.com/docs/en/managed-agents/vaults) in its database. With a `secret_store` section, the server writes each new vault credential’s secret to your secret manager, under a name prefix that you reserve for it. The database keeps only a reference.

Add the block for your secret manager to the [settings file](https://platform.claude.com/docs/en/managed-agents/self-hosted/configuration-reference#where-settings-go):

<Tabs>
  <Tab title="AWS Secrets Manager">
    ```yaml
    secret_store:
      type: aws_secrets_manager
      region: us-east-1
      prefix: cma-server/prod/
    ```
  </Tab>

  <Tab title="Google Cloud Secret Manager">
    ```yaml
    secret_store:
      type: gcp_secret_manager
      project: my-project        # the project ID, not its number
      prefix: cma-server-prod--
    ```
  </Tab>

  <Tab title="Azure Key Vault">
    ```yaml
    secret_store:
      type: azure_key_vault
      vault_url: https://my-vault.vault.azure.net
      prefix: cma-server-prod--
    ```
  </Tab>

  <Tab title="HashiCorp Vault">
    ```yaml
    secret_store:
      type: hashicorp_vault
      address: https://vault.internal:8200
      prefix: cma-server/prod/
      approle:
        role_id: <role-id>
        secret_id_file: /run/vault/secret-id
      #kubernetes: { role: cma-server }
      #token_file: /run/vault/token
    ```

    Set exactly one of the three login methods:

    * **`approle`:** Use it with Docker Compose, on a host, or with the server Helm chart. The server logs in with a role ID, and with a secret ID that it reads from a file.
    * **`kubernetes`:** Use it only on a Kubernetes install of your own, whose server pod has a service account token. The server logs in with that token. The server Helm chart gives the server’s pods no such token, so this method doesn’t work with the chart.
    * **`token_file`:** Use it for any other Vault login method. Run Vault Agent beside the server, and have it write its token to this file.

    With the server Helm chart, give the server the secret ID in a Secret:

    1. Put the secret ID in a Secret in the server’s namespace, and name that Secret in the chart’s `server.extensionFiles.secretName`.
    2. Set `approle.secret_id_file` to the secret ID’s path. The chart mounts each key of that Secret as a file under `/run/cma-server/extension-files/`, so a key named `secret-id` is at `/run/cma-server/extension-files/secret-id`.

    For the `kubernetes` method, bind the Vault Kubernetes role to the server’s namespace and service account, not to the sandboxes’ namespace, `cma`.
  </Tab>
</Tabs>

### Grant access

Give the server one identity, and confine it to the prefix. The `iam/` directory of the archive has a file for each secret manager:

* **AWS Secrets Manager:** Replace the placeholders in `aws-secrets-manager-policy.json`, and attach the policy to the identity that the server runs as.
* **Google Cloud Secret Manager:** Run the commands in the comments of `gcp-secret-manager-role.yaml`.
* **Azure Key Vault:** An Azure role covers a whole key vault, not a prefix. So give the deployment a key vault of its own, one that uses Azure role-based access control. Replace `SUBSCRIPTION_ID` in `azure-key-vault-role.json`, and create a custom role from it. Assign the role on the key vault to the identity that the server runs as.
* **HashiCorp Vault:** Replace the placeholders in `hashicorp-vault-policy.hcl`, and attach the policy to the identity that the server runs as.

To AWS and Google Cloud, the server authenticates as it does for inference. To Azure Key Vault, it authenticates with Microsoft Entra ID, as it does for [Microsoft Foundry](https://platform.claude.com/docs/en/managed-agents/self-hosted/inference-provider#microsoft-foundry).

### Check the setup

Run `validate-store` before the first start and after any policy change. It creates, reads, and deletes a test secret under the prefix, without starting the server. Run the command where the server runs, with the server’s environment:

* **Docker Compose:** Run it in the server’s container. On Arm, replace `linux_amd64` in this command with `linux_arm64`:

  ```bash
  docker compose exec cma-server /opt/cma-server/bin/linux_amd64/cma-server validate-store -config /etc/cma-server/config.yaml
  ```

* **On a host:**

  ```bash
  ./cma-server validate-store -config /etc/cma-server/config.yaml
  ```

* **Kubernetes:** Run the same command as a Job under the server’s service account.

A run that passes ends with a line that says `pass`, and exits with code `0`.

With Azure Key Vault, run this check against your key vault before you rely on it.

### Secret manager limits

* **Choose the settings once.** After any of these changes, the server no longer finds the secrets that it wrote before the change:

  * You remove the `secret_store` section.
  * You change `type`, `prefix`, `region`, `project`, `vault_url`, `mount`, or `namespace`. The last two are optional HashiCorp Vault settings.
  * You point `address` at another Vault.

  The server finds those secrets again only when you restore the old values.

* **One identity reads the whole prefix.** If two groups must not be able to reach each other’s credentials, give each group its own deployment. Each deployment needs its own prefix or key vault and its own identity.

## Environment variable credentials

With an [environment variable credential](https://platform.claude.com/docs/en/managed-agents/vaults#add-a-credential), an agent’s commands can call a service while the sandbox holds only a placeholder for the secret. The egress gateway puts the real value into requests to the hosts that the credential lists.

The gateway, `cma-egress`, is a proxy in the release archive that stands between your sandboxes and the internet. It is off by default, and your server accepts these credentials only with the gateway on.

With the gateway on, two limits apply to your sandboxes:

* Sandboxes reach the internet only through the gateway.
* The gateway connects only to the hosts that you list in the server’s `egress.allowed_hostnames` setting.

List exact public hostnames, with no wildcards. Include every host that your agents’ commands download from.

If you built your own sandbox image, start the worker through `cma-with-egress`, as [Build your own sandbox image](https://platform.claude.com/docs/en/managed-agents/self-hosted/call-the-api#what-an-image-of-your-own-needs) shows.

### Turn on the gateway in the Compose stack

From the directory that holds `docker-compose.yml`, add two lines to `.env`. The first lists the hosts that the gateway connects to, with commas between them. The second loads the gateway’s Compose file. Then start the stack:

```bash
echo 'CMA_EGRESS__ALLOWED_HOSTNAMES=api.github.com' >> .env
echo 'COMPOSE_FILE=docker-compose.yml:docker-compose.egress.yml' >> .env
docker compose up --build -d
```

If you use another Compose file too, add it to the `COMPOSE_FILE` line. A `COMPOSE_FILE` variable in your shell overrides the one in `.env`, so unset the shell’s variable.

The gateway’s file sets the server’s other `egress` settings, so don’t add an `egress` section to `compose.config.yaml`.

### Turn on the gateway on Kubernetes

These steps start from the deployment in [Deploy on Kubernetes](https://platform.claude.com/docs/en/managed-agents/self-hosted/kubernetes). They use that page’s `REGISTRY`, `TAG`, and `PLATFORM` variables and its two values files. Run the commands from the top directory of the installed release’s archive, with OpenSSL 3.0 or later.

#### Prepare the cluster

In these cases, prepare your cluster first:

* **You use Azure Kubernetes Service (AKS):** Meet the [AKS requirements for `gateway` mode](https://platform.claude.com/docs/en/managed-agents/self-hosted/kubernetes#other-clusters).
* **You use node-level DNS:** Turn it off on sandbox nodes, because sandboxes that can reach it fail their [startup checks](https://platform.claude.com/docs/en/managed-agents/self-hosted/kubernetes#startup-checks).
* **Your own network policies allow cluster DNS:** [Exclude sandboxes from those policies](https://platform.claude.com/docs/en/managed-agents/self-hosted/kubernetes#cluster-dns).

#### Check your server’s ports

The server chart’s upgrade in these steps also adds a network policy over the servers’ pods. Check two of the ports that it covers before you start:

* **Port 9464, the metrics port:** The policy closes it. If Prometheus scrapes that port, set `server.telemetry.prometheus.scraper.namespace` in `cma-server-values.yaml` to the namespace that Prometheus runs in.
* **Port 8400, the API’s port:** The policy admits every source. If a policy of your own limits who reaches port 8400, that limit stops working. Network policies add up, so a connection gets through if any one policy admits it.

To keep your own limit on port 8400, add `egressGateway.ownAPIPortPolicy: true` when you edit `cma-server-values.yaml` in step 4 of [Install the egress gateway](https://platform.claude.com/docs/en/managed-agents/self-hosted/agent-identity#install-the-gateway). Your policies must then allow these sources on that port:

* Your clients or load balancer
* Sandboxes and the dispatcher in the `cma` namespace
* Pods labeled `anthropic.com/role: environment` in the `cma-server` namespace

With that setting, allow any Prometheus scraper on port 9464 in your own policies instead of setting `scraper.namespace`.

#### Install the egress gateway

If a tool such as Argo CD manages your deployment, turn off its automated sync, or it can undo your changes and restart what you stop. Leave it off until everything runs again and the tool’s source matches what you deployed.

To install the egress gateway, follow these steps:

<Steps>
  <Step title="Build and push the gateway’s image">
    ```bash
    docker buildx build --platform "$PLATFORM" -f kubernetes/egress/Dockerfile -t "$REGISTRY/cma-egress:$TAG" --push .
    ```
  </Step>

  <Step title="Create the certificate authority and the gateway key">
    ```bash
    (umask 077 && openssl req -x509 -newkey ec -pkeyopt ec_paramgen_curve:P-384 -pkeyopt ec_param_enc:named_curve -nodes -days 825 \
      -subj "/CN=cma-server egress gateway" \
      -addext "basicConstraints=critical,CA:TRUE,pathlen:0" \
      -addext "keyUsage=critical,keyCertSign,cRLSign" \
      -addext "subjectKeyIdentifier=hash" \
      -keyout egress-ca.key -out egress-ca.crt)
    kubectl -n cma create secret tls cma-egress-ca --cert=egress-ca.crt --key=egress-ca.key
    kubectl -n cma-server create configmap cma-egress-ca --from-file=ca.crt=egress-ca.crt
    GATEWAY_KEY=$(openssl rand -hex 32)
    printf %s "$GATEWAY_KEY" | kubectl -n cma create secret generic cma-egress-gateway-key --from-file=gateway-key=/dev/stdin
    printf %s "$GATEWAY_KEY" | kubectl -n cma-server create secret generic cma-egress-gateway-key --from-file=gateway-key=/dev/stdin
    unset GATEWAY_KEY
    ```

    Then delete `egress-ca.key`, the certificate authority’s private key. Anyone who holds it can impersonate any website to your sandboxes. The certificate is valid for 825 days. See [Renew the certificate](https://platform.claude.com/docs/en/managed-agents/self-hosted/agent-identity#renew-the-certificate).
  </Step>

  <Step title="Remove the sandboxes of earlier sessions">
    <Warning>
      This step permanently deletes the `/workspace` files of every session in the environment, including finished ones. First, [copy the files that you need](https://platform.claude.com/docs/en/managed-agents/self-hosted/restore-a-backup#copy-files).
    </Warning>

    If the environment has run no sessions, skip this step. Sandboxes from before the change can’t start their workers afterward, so delete them all:

    ```bash
    kubectl -n cma scale deployment cma-dispatcher --replicas=0
    kubectl -n cma delete sandboxwarmpools --all
    kubectl -n cma delete sandboxclaims --all
    ```

    On Google Kubernetes Engine (GKE), also run this command:

    ```bash
    kubectl -n cma delete sandboxes --all
    ```

    Repeat `kubectl -n cma get sandboxes,pods,pvc` until it finds nothing. The `helm upgrade` in the step “Turn on the sandboxes’ side” starts the dispatcher again.
  </Step>

  <Step title="Turn on the server’s side">
    Choose a free IPv4 address in the cluster’s Service range for the gateway. The `CLUSTER-IP` column of `kubectl get svc -A` shows addresses in that range. Add this to `cma-server-values.yaml`. If the file already has a `server` block, merge these lines into it:

    ```yaml
    egressGateway:
      enabled: true
      proxyAddress: 34.118.224.53:3128   # the address that you chose, and port 3128
    server:
      config:
        egress:
          allowed_hostnames:
            - api.github.com
    ```

    Then run the upgrade:

    ```bash
    helm upgrade cma-server kubernetes/server/chart --namespace cma-server -f cma-server-values.yaml --wait
    ```
  </Step>

  <Step title="Turn on the sandboxes’ side">
    Run `kubectl -n cma-server get svc` to list the server’s two Services. In a new install, they are named `cma-server` and `cma-server-egress`.

    In `cma-values.yaml`, change `egress.mode` to `gateway`, and add a `gateway` block under `egress`. Give the block the two names that the command listed:

    ```yaml
    egress:
      mode: gateway
      gateway:
        serviceIP: 34.118.224.53   # the address that you chose
        serverService: cma-server
        serverEgressService: cma-server-egress
        apiServerCIDRs:
          - 203.0.113.10/32        # the cluster's API endpoint
    ```

    Keep the file’s other `egress` values. To print the API endpoint’s addresses and port, run `kubectl get endpoints kubernetes -n default`. If the port isn’t 443, also set `egress.gateway.apiServerPort`.

    If Amazon VPC CNI enforces network policy, leave `apiServerPort` at `443`. In that case, also add the `CLUSTER-IP` from `kubectl get service kubernetes -n default` to `apiServerCIDRs` as a `/32`.

    Then, run the upgrade:

    ```bash
    helm upgrade cma kubernetes/chart --namespace cma -f cma-values.yaml --wait
    ```

    If the upgrade stops on a conflict over `.spec.replicas`, run `kubectl -n cma scale deployment cma-dispatcher --replicas=1`, and then run the upgrade again.
  </Step>
</Steps>

### Add a credential

Create an environment variable credential as [Add a credential](https://platform.claude.com/docs/en/managed-agents/vaults#add-a-credential) shows. The hosted guides say that these credentials aren’t supported with self-hosted sandboxes. That describes the hosted service, not your server.

Your server adds rules of its own. It refuses a request that breaks one with a `400` error that names the field. Two of those rules follow:

* `networking` (csharp, go: `Networking`) must have the type `limited`, and every host in `allowed_hosts` (java, php: `allowedHosts`; csharp, go: `AllowedHosts`) must be on the server’s `egress.allowed_hostnames` list.
* `injection_location` (java, php: `injectionLocation`; csharp, go: `InjectionLocation`) must be `{"header": true}` in JSON, and can’t be left out.

After you add a host to the server’s list, apply the change. On Docker Compose, run `docker compose up -d`. On Kubernetes, follow [Apply a change to the settings file](https://platform.claude.com/docs/en/managed-agents/self-hosted/configuration-reference#apply-a-change-to-the-settings-file).

### Check the egress gateway

Create a session with the credential’s vault, and ask the agent to run two commands. This example is for a credential named `GITHUB_TOKEN` that lists `api.github.com`:

```bash
printenv GITHUB_TOKEN
curl -sS -H "Authorization: Bearer $GITHUB_TOKEN" https://api.github.com/user
```

The first command prints a placeholder that starts with `cma_ph_`. The second prints the profile of the token’s GitHub account, because the gateway replaced the placeholder with the token. The gateway refuses a request to a host that isn’t on your list with a `403` error.

On Kubernetes, if every request gets a `503` error, your cluster’s network probably rewrites the pods’ addresses, as the `--masquerade-all` option of kube-proxy does. The gateway tells sandboxes apart by their pods’ addresses, so those addresses must reach it unchanged.

### Renew the certificate

On Kubernetes, renew the certificate while no session runs. Repeat the whole step “Create the certificate authority and the gateway key” in [Turn on the gateway on Kubernetes](https://platform.claude.com/docs/en/managed-agents/self-hosted/agent-identity#turn-on-the-gateway-on-kubernetes). It creates the certificate authority and the gateway key again, so you don’t need the `egress-ca.key` file that you deleted. Make one change: add `--dry-run=client -o yaml | kubectl apply -f -` to the end of each of the four lines that run `kubectl create`. A line that ends in `--from-file=gateway-key=/dev/stdin`, for example, then ends in `--from-file=gateway-key=/dev/stdin --dry-run=client -o yaml | kubectl apply -f -`.

Then restart the servers and the gateway:

```bash
kubectl -n cma-server rollout restart deployment -l anthropic.com/role=server
kubectl -n cma rollout restart deployment/cma-egress
```

### Egress gateway limits

* **Headers:** The gateway puts a value only into a request header, never into a URL or a body. By default, the only header is `Authorization`. To allow others, list them together with `Authorization` in `egress.swap_header_names`, or in `CMA_EGRESS__SWAP_HEADER_NAMES` in `.env` for the Compose stack.
* **Programs that ignore proxy variables:** Sandboxes find the gateway through `HTTPS_PROXY` and related variables. Java tools such as Maven and Gradle don’t read those variables, so they reach nothing.