---
title: Configuration reference
url: https://platform.claude.com/docs/en/managed-agents/self-hosted/configuration-reference
description: See where the settings of a self-hosted Claude Managed Agents server go, and look up each setting's key, environment variable, default, and purpose.
---

<Note>
  To request access to self-hosted Claude Managed Agents, contact your Anthropic account team. If you belong to a Claude Console organization that already has access, [sign in to the Claude Console](https://platform.claude.com) and switch to that organization. Then reload this page.
</Note>

This page shows where the settings of a self-hosted Claude Managed Agents server go, and lists them. To set up a feature, see [Single sign-on](https://platform.claude.com/docs/en/managed-agents/self-hosted/configure), [Agent identity and credentials](https://platform.claude.com/docs/en/managed-agents/self-hosted/agent-identity), and [Inference provider](https://platform.claude.com/docs/en/managed-agents/self-hosted/inference-provider).

## Where settings go

The server reads its settings from one YAML file, and its credentials from its environment.

* **Docker Compose:** The file is `compose.config.yaml`, beside `docker-compose.yml` in the extracted archive.
* **Kubernetes:** The file is the `server.config` value of the server Helm chart. Edit it in your values file. See [Deploy on Kubernetes](https://platform.claude.com/docs/en/managed-agents/self-hosted/kubernetes).

If the server rejects a setting that the self-hosted pages show, [upgrade the server](https://platform.claude.com/docs/en/managed-agents/self-hosted/upgrade). `cma-server.example.yaml`, at the top of the archive, annotates the common keys.

Credentials never go in the file. The server reads them from environment variables, or from the identity that your cloud attaches to the host.

### Apply a change to the settings file

After you edit the file, restart your servers and check that they started:

<Tabs>
  <Tab title="Docker Compose">
    1. From the directory that holds the file, run `docker compose restart cma-server`.
    2. Check that `docker compose ps cma-server` shows `healthy`. The restart succeeds even if the server can’t start.
  </Tab>

  <Tab title="Kubernetes">
    1. Use the installed release’s archive, not a newer one. Unless your values set `image.tag` or `image.reference`, the chart deploys its own release’s image. A newer archive can therefore upgrade your servers and your database without the backup that [Upgrade self-hosted Claude Managed Agents](https://platform.claude.com/docs/en/managed-agents/self-hosted/upgrade) calls for. Helm can also drop any values file or `--set` value that you leave out. From the archive’s top directory, run `helm upgrade cma-server kubernetes/server/chart --namespace cma-server --wait` with every values file and `--set` value that your servers use now.
    2. Restart the servers with `kubectl -n cma-server rollout restart deployment -l anthropic.com/role=server`.
    3. Check the result with `kubectl -n cma-server rollout status deployment -l anthropic.com/role=server --timeout=5m`, and fix a failure right away. If the new servers can’t start, the old ones keep the old settings only until they restart.
  </Tab>
</Tabs>

### Pass a credential to the Compose stack

Unless a page says to, don’t set a variable for a setting that belongs in the settings file. If the file depends on that setting, `docker compose up` can fail and leave the server down.

In the Compose stack, the server container receives only the variables in the `environment:` list of the `cma-server` service in `docker-compose.yml`. To pass another one:

1. Add its name to that list, and set its value in `.env`.
2. If the credential is a file, put the file beside `docker-compose.yml`, and add a line such as `- ./gcp-key.json:/etc/cma-server/gcp-key.json:ro` to the `x-server-mounts` list in `docker-compose.yml`. The path after the first colon is the file’s path inside the container. Use that path as the variable’s value in `.env`, or as the value of the setting that names the file.
3. Run `docker compose up -d`. A restart doesn’t reread `.env`.

An upgrade replaces `docker-compose.yml`, so repeat these edits in the new release’s file before you start its stack.

## How to read the tables

Each setting has a key in the [settings file](https://platform.claude.com/docs/en/managed-agents/self-hosted/configuration-reference#where-settings-go), and most settings also have an environment variable. A variable overrides the file, and the file overrides the default. The server doesn’t start if its settings file has an unknown key, and the error says where the key is.

* **Keys:** Each dot in a key is a level of nesting in the file. For example, `server.addr` is the `addr` key in the `server` section.
* **Variables:** A variable’s name is `CMA_` and then the key in capitals, with two underscores in place of each dot.
* **File only:** The setting has no variable.
* **Environment only:** The server doesn’t start if the setting is in the file.
* **`bedrock` only, and similar labels:** The setting works only with that provider, store, or secret manager. If you set it while you use a different one, the server doesn’t start.
* **Lists:** A list is a YAML list in the file, and a comma-separated string in a variable.
* **Durations:** A duration is a number with a unit, such as `30s`, `5m`, or `1h`.
* **Integers:** An integer is plain digits, with no sign, leading zero, or underscore.
* **Text:** In the file, quote text that looks like a number or boolean, such as `"0123"`. Otherwise, the server might not start, or Helm might change the value with no error.

At startup, the server logs the settings that you set and most defaults, each with where its value came from, such as `server.addr=0.0.0.0:8400 (file)`. It logs `***` in place of a secret.

## Server and logging

| Setting<br />Environment variable | Default | Description |
| ----- | ----- | ----- |
| `server.addr`<br />`CMA_SERVER__ADDR` | `127.0.0.1:8400` | The address that the server listens on. |
| `server.api_key`<br />`CMA_SERVER__API_KEY` | None | The [server API key](https://platform.claude.com/docs/en/managed-agents/self-hosted#the-three-credentials). Required with `store.backend: postgres`, unless `auth.refuse_server_api_key` is `true`. With `memory`, if you set no key, the server generates one, saves it in a file, and logs the file’s path. |
| `server.id_marker`<br />`CMA_SERVER__ID_MARKER` | `local` | What follows the prefix in each ID that the server creates. `local` gives `sesn_local_01…`, and `none` gives `sesn_01…`, as on the hosted service. |
| `server.shutdown_delay`<br />`CMA_SERVER__SHUTDOWN_DELAY` | `0s` | How long the server keeps serving after a stop signal, while its readiness probe answers `not_ready`. The maximum is `5m`. |
| `server.max_connections`<br />`CMA_SERVER__MAX_CONNECTIONS` | `0` | The most connections that the server holds open at once on `server.addr`. `0` means no limit. At the limit, a new connection waits until another closes or its client gives up. Event streams, worker polls, and health probes all count. On Kubernetes, the kubelet restarts a pod whose probes wait too long. |
| `logging.format`<br />`CMA_LOGGING__FORMAT` | `text` | The log format, `text` or `json`. |
| `logging.level`<br />`CMA_LOGGING__LEVEL` | `info` | The lowest level that the server logs. The values are `debug`, `info`, `warn`, and `error`. |
| `logging.errors`<br />`CMA_LOGGING__ERRORS` | `false` | Whether the log includes the error messages of `4xx` and `5xx` responses. A message can quote a value that the client sent. |
| `health.check_interval`<br />`CMA_HEALTH__CHECK_INTERVAL` | `60s` | How often the server checks its inference credential for the readiness probe. The minimum is `5s`. |
| `health.upstream_affects_readiness`<br />`CMA_HEALTH__UPSTREAM_AFFECTS_READINESS` | `true` | Whether the readiness probe answers `503` while the inference provider rejects the server’s credential. |

## Database

Every setting in this table except `store.backend` applies only with `store.backend: postgres`.

| Setting<br />Environment variable | Default | Description |
| ----- | ----- | ----- |
| `store.backend`<br />`CMA_STORE__BACKEND` | `memory` | Where the server keeps its data. The values are `memory`, which a restart erases, and `postgres`. |
| `store.database_url`<br />`CMA_STORE__DATABASE_URL` | None | The PostgreSQL connection string. Required with `postgres`. If you write your own, follow the [connection string rules](https://platform.claude.com/docs/en/managed-agents/self-hosted/upgrade/special-cases#database-connections). |
| `store.control_database_url`<br />`CMA_STORE__CONTROL_DATABASE_URL` | The value of `store.database_url` | The connection string for the server’s own upkeep connections, such as its heartbeat. |
| `store.listen_database_url`<br />`CMA_STORE__LISTEN_DATABASE_URL` | The value of `store.database_url` | The connection string for the one connection on which the server listens for notifications. A connection pooler in transaction mode can’t carry that connection. |
| `store.migrate_database_url`<br />`CMA_STORE__MIGRATE_DATABASE_URL` | The value of `store.database_url` | The connection string that the server’s `migrate` command uses. A connection pooler in transaction mode can’t carry that connection. |
| `store.migrate_grant_to`<br />`CMA_STORE__MIGRATE_GRANT_TO` | None | The database role that your servers use if a different role runs `migrate`. Each migration grants your servers’ role the privileges that it needs. On Kubernetes, set the chart’s `migrate.grantTo` instead. |
| `store.pool_max_conns`<br />`CMA_STORE__POOL_MAX_CONNS` | `24` | The most database connections that one server’s pool opens. The minimum is `4`. |
| `store.event_poll_interval`<br />`CMA_STORE__EVENT_POLL_INTERVAL` | `25ms` | How often each server asks the database for the latest events in the sessions that its clients are streaming. An event that another server recorded waits at most about this long to reach the stream. |
| `store.credentials_encryption_key`<br />`CMA_STORE__CREDENTIALS_ENCRYPTION_KEY`<br />Environment only | None | The key that encrypts stored credentials in the database, as 32 random bytes in base64. The Docker Compose and Kubernetes installs set it. The server doesn’t start without it, unless `store.allow_unencrypted_credentials` is `true`. |
| `store.allow_unencrypted_credentials`<br />`CMA_STORE__ALLOW_UNENCRYPTED_CREDENTIALS` | `false` | Whether the server can start without `store.credentials_encryption_key`. Without the key, it stores credentials in the database in plain text. Some deployments [always need the key](https://platform.claude.com/docs/en/managed-agents/self-hosted/configuration-reference#encryption-key). |
| `store.credentials_encryption_keys_retiring`<br />`CMA_STORE__CREDENTIALS_ENCRYPTION_KEYS_RETIRING`<br />Environment only | None | Earlier encryption keys that the server can still decrypt with during a key rotation. This setting needs `store.credentials_encryption_key`. |

### Encryption key

If you lose or overwrite your only copy of the encryption key, you lose the credentials that it encrypted. Even with `store.allow_unencrypted_credentials`, you need a key in these cases:

* The database has ever had one.
* You use Docker Compose.
* You set `git.allowed_hostnames`.
* You store [OAuth credentials](https://platform.claude.com/docs/en/managed-agents/self-hosted/mcp-servers#oauth) without a secret manager.

On Kubernetes, the Secret that holds your server’s keys must have a `CMA_STORE__CREDENTIALS_ENCRYPTION_KEY` entry, even an empty one.

## Inference provider

To set up a provider, see [Inference provider](https://platform.claude.com/docs/en/managed-agents/self-hosted/inference-provider).

| Setting<br />Environment variable | Default | Description |
| ----- | ----- | ----- |
| `inference.provider`<br />`CMA_INFERENCE__PROVIDER` | `anthropic` | Where the server sends model calls. The values are `anthropic`, `bedrock`, `vertex`, `foundry`, and `gateway`. |
| `inference.headers`<br />File only | None | Request headers that the server adds to every model call, as a map of header name to value. Quote every fixed value. The server refuses to start on an unquoted value that YAML doesn’t read as text, such as `true` or `0042`. A value can also [identify the call or its session](https://platform.claude.com/docs/en/managed-agents/self-hosted/configuration-reference#request-headers). |
| `inference.model_fallback`<br />`CMA_INFERENCE__MODEL_FALLBACK` | `true` | `anthropic` only. Whether model calls ask for [server-side fallback](https://platform.claude.com/docs/en/build-with-claude/refusals-and-fallback/server-side-fallback). Those calls carry a `fallbacks` field and the header `anthropic-beta: server-side-fallback-2026-07-01`. A proxy that you name in `ANTHROPIC_BASE_URL` might reject the field or the header. If it answers with a `400` or a `422`, the server sends the call again without them. |
| `inference.metadata.user_id`<br />`CMA_INFERENCE__METADATA__USER_ID` | None | `anthropic` and `foundry` only, or `gateway` with `format: anthropic-messages`. One identifier that the server sends as `metadata.user_id` with every model call. The startup log prints it. Without this setting, the server sends the label `cma-server`. You can’t turn `metadata.user_id` off. If the provider or a proxy rejects it, every model call fails. See [What leaves your network](https://platform.claude.com/docs/en/managed-agents/self-hosted-data-and-access#what-leaves-your-network). |

### Request headers

To meter usage by agent or person, write a value in `inference.headers` as `{ from: <source> }`. The sources include the following:

| Source | Value |
| ----- | ----- |
| `request_id` | The ID of the model call |
| `session_id` | The ID of the session |
| `agent_id` | The ID of the session’s agent, even on a subagent’s calls |
| `environment_id` | The ID of the session’s environment |
| `creator_subject` | The single sign-on subject of the session’s creator (`server` for the server API key) |
| `creator_issuer` | The `issuer_url` of the creator’s identity provider (`cma` for the server API key) |

The two creator sources are for metering at your own model gateway, not for granting access. The server omits them from calls to an inference provider’s own hostname. A subject can be an email address, so have your model gateway remove both headers before it forwards a call.

### Earlier thinking

The server can send a model’s earlier thinking back with each call so that the model [keeps its reasoning](https://platform.claude.com/docs/en/build-with-claude/preserved-thinking/prefix-checks#outcomes).

| Setting<br />Environment variable | Default | Description |
| ----- | ----- | ----- |
| `inference.thinking_binding`<br />`CMA_INFERENCE__THINKING_BINDING` | `true` (`false` with `gateway`) | `anthropic` and `bedrock` only, or `gateway` with `format: anthropic-messages`. Whether the server sends the `thinking.block_binding` field and the `thinking-binding-controls-2026-08-01` beta. |

Where the setting is off or unavailable, [models that omit thinking text by default](https://platform.claude.com/docs/en/build-with-claude/thinking/reference/configuration#display-defaults-by-model) lose their earlier reasoning with no error.

Change the default in these cases:

* **Your model gateway [forwards the field and the beta](https://platform.claude.com/docs/en/managed-agents/self-hosted/inference-provider#model-gateway):** Turn the setting on for the `gateway` provider.
* **Turns fail because your provider or model gateway refuses the field or the beta:** Turn the setting off. Some refusals don’t fail the turn, because the server resends the call without the field and the beta.

### Cloud providers

| Setting<br />Environment variable | Default | Description |
| ----- | ----- | ----- |
| `inference.region`<br />`CMA_INFERENCE__REGION` | None | `bedrock` and `vertex` only. The AWS Region, or the location in Google Cloud’s Agent Platform. Required with `vertex`. Without it, `bedrock` uses the Region that the AWS SDK’s default chain finds. |
| `inference.project_id`<br />`CMA_INFERENCE__PROJECT_ID` | None | `vertex` only. The Google Cloud project that the calls are made in. Required unless the Google credential names a project. |
| `inference.api`<br />`CMA_INFERENCE__API` | `invoke_model` | `bedrock` only. The Amazon Bedrock API that carries the calls, `invoke_model` or `messages`. `messages` is the endpoint that [Claude in Amazon Bedrock (`bedrock-mantle`)](https://platform.claude.com/docs/en/build-with-claude/claude-in-amazon-bedrock) describes. With it, the server’s AWS role needs `bedrock-mantle:CreateInference` in place of `bedrock:InvokeModel` and `bedrock:InvokeModelWithResponseStream`. |
| `inference.list_models`<br />`CMA_INFERENCE__LIST_MODELS` | `true` | `bedrock` only. Whether the server reads Amazon Bedrock’s lists of Claude models. With those lists, agents can use a model that came out after your server’s release. |
| `inference.model_id_prefix`<br />`CMA_INFERENCE__MODEL_ID_PREFIX` | `us.anthropic.` | `bedrock` only. The text that the server puts before each model ID. With `inference.api: messages`, the default is `anthropic.`. |
| `inference.model_id_overrides`<br />File only | None | `bedrock`, `vertex`, and `foundry` only. A map of model ID to the exact ID that the provider expects. With `foundry`, that ID is a deployment name. |
| `inference.foundry.resource`<br />`CMA_INFERENCE__FOUNDRY__RESOURCE` | None | `foundry` only. The name of the Foundry resource. Set this or `inference.foundry.base_url`, not both. |
| `inference.foundry.base_url`<br />`CMA_INFERENCE__FOUNDRY__BASE_URL` | None | `foundry` only. By default, calls go to `https://<resource>.services.ai.azure.com/anthropic`. To reach the resource at another address, such as a proxy, set that URL here instead. It ends in `/anthropic`. |

### Model gateway

These settings apply only with `inference.provider: gateway`. See [Model gateway](https://platform.claude.com/docs/en/managed-agents/self-hosted/inference-provider#model-gateway).

| Setting<br />Environment variable | Default | Description |
| ----- | ----- | ----- |
| `inference.gateway.url`<br />`CMA_INFERENCE__GATEWAY__URL` | None | Required. The URL that receives model calls. With `bedrock-invoke` and `vertex-raw-predict`, `{model}` marks where the model ID goes. With `vertex-raw-predict`, the URL must end in `/{model}:rawPredict`. |
| `inference.gateway.format`<br />`CMA_INFERENCE__GATEWAY__FORMAT` | None | Required. The request format that the gateway accepts: `bedrock-invoke`, `anthropic-messages`, or `vertex-raw-predict`. |
| `inference.gateway.model_map`<br />File only | None | Required. A map of each model ID that agents can name to the ID that the gateway expects. Quote every value, as for `inference.headers`. |
| `inference.gateway.streaming`<br />`CMA_INFERENCE__GATEWAY__STREAMING` | `true` with `anthropic-messages` and `false` with other formats | Whether the server sends the format’s streamed call, so that replies arrive as the model produces them. With `bedrock-invoke`, that call goes to the same URL with `-with-response-stream` appended. With `vertex-raw-predict`, that call goes to the same URL with `:streamRawPredict` in place of `:rawPredict`. Leave `:rawPredict` in `inference.gateway.url`. |
| `inference.credentials.supplier`<br />`CMA_INFERENCE__CREDENTIALS__SUPPLIER` | None | Required. Where the gateway’s credential comes from. `env` means one long-lived key, `oauth_exchange` means short-lived tokens, and `azure` means Microsoft Entra ID tokens issued to the server’s own Azure identity. |
| `inference.credentials.env.var`<br />`CMA_INFERENCE__CREDENTIALS__ENV__VAR` | None | Required with `env`. The name of the environment variable that holds the key. |
| `inference.credentials.azure.scope`<br />`CMA_INFERENCE__CREDENTIALS__AZURE__SCOPE` | None | Required with `azure`. The scope that the server requests tokens for: the application ID URI or the application ID of your gateway’s app registration, followed by `/.default`. |
| `inference.credentials.send_as.header`<br />`CMA_INFERENCE__CREDENTIALS__SEND_AS__HEADER` | `Authorization` | The request header that carries the credential. |
| `inference.credentials.send_as.scheme`<br />`CMA_INFERENCE__CREDENTIALS__SEND_AS__SCHEME` | `Bearer` | The word that precedes the credential in the header. Under any header other than `Authorization`, the default is no scheme. |
| `inference.credentials.renew_before`<br />`CMA_INFERENCE__CREDENTIALS__RENEW_BEFORE` | `90s` | With `oauth_exchange`, how early the server replaces a token. It stops using a cached token this long before the token expires, and gets another one for the next model call. Keep the value below your tokens’ lifetime. The server refuses any token that is valid for less than this value. |

### Short-lived gateway tokens

These settings apply only with `inference.credentials.supplier: oauth_exchange`. See [Short-lived tokens](https://platform.claude.com/docs/en/managed-agents/self-hosted/inference-provider#short-lived-tokens). The `exchange` settings are optional as a group. Without them, the server sends the gateway what the callback returns.

| Setting<br />Environment variable | Default | Description |
| ----- | ----- | ----- |
| `inference.credentials.assertion.url`<br />`CMA_INFERENCE__CREDENTIALS__ASSERTION__URL` | None | Required. The URL of the HTTP callback that returns a signed assertion. |
| `inference.credentials.assertion.auth.type`<br />`CMA_INFERENCE__CREDENTIALS__ASSERTION__AUTH__TYPE` | None | Required. How the server authenticates to the callback, `mtls` or `bearer_file`. |
| `inference.credentials.assertion.auth.cert_file`<br />`CMA_INFERENCE__CREDENTIALS__ASSERTION__AUTH__CERT_FILE` | None | Required with `mtls`. The path of the server’s client certificate. |
| `inference.credentials.assertion.auth.key_file`<br />`CMA_INFERENCE__CREDENTIALS__ASSERTION__AUTH__KEY_FILE` | None | Required with `mtls`. The path of the client certificate’s private key. |
| `inference.credentials.assertion.auth.token_file`<br />`CMA_INFERENCE__CREDENTIALS__ASSERTION__AUTH__TOKEN_FILE` | None | Required with `bearer_file`. The path of a file that holds the bearer token. |
| `inference.credentials.assertion.auth.ca_file`<br />`CMA_INFERENCE__CREDENTIALS__ASSERTION__AUTH__CA_FILE` | None | The path of a PEM file with the certificate authorities that the server trusts for the callback. |
| `inference.credentials.assertion.forward_metadata`<br />`CMA_INFERENCE__CREDENTIALS__ASSERTION__FORWARD_METADATA` | None | The session metadata keys whose values the server sends to the callback. They arrive as `session.metadata` in the request body. The values are whatever the API caller wrote, so check them against your own records. |
| `inference.credentials.exchange.token_url`<br />`CMA_INFERENCE__CREDENTIALS__EXCHANGE__TOKEN_URL` | None | Required for an exchange. The OAuth token endpoint where the server exchanges the assertion for a token. |
| `inference.credentials.exchange.grant_type`<br />`CMA_INFERENCE__CREDENTIALS__EXCHANGE__GRANT_TYPE` | None | Required for an exchange. The `grant_type` that the server sends, such as `urn:ietf:params:oauth:grant-type:jwt-bearer`. |
| `inference.credentials.exchange.client_id`<br />`CMA_INFERENCE__CREDENTIALS__EXCHANGE__CLIENT_ID` | None | Required with `exchange.auth`. The server’s OAuth client ID. |
| `inference.credentials.exchange.scope`<br />`CMA_INFERENCE__CREDENTIALS__EXCHANGE__SCOPE` | None | The scopes that the server requests, separated by spaces. |
| `inference.credentials.exchange.params`<br />File only | None | Up to 16 extra request parameters, as a map of parameter name to value. |
| `inference.credentials.exchange.auth.type`<br />`CMA_INFERENCE__CREDENTIALS__EXCHANGE__AUTH__TYPE` | None | How the server authenticates to the token endpoint. For a client secret, use `client_secret_basic` or `client_secret_post`. |
| `inference.credentials.exchange.auth.secret_file`<br />`CMA_INFERENCE__CREDENTIALS__EXCHANGE__AUTH__SECRET_FILE` | None | Required with `client_secret_basic` or `client_secret_post`. The path of a file that holds the client secret. |
| `inference.credentials.exchange.encoding`<br />`CMA_INFERENCE__CREDENTIALS__EXCHANGE__ENCODING` | `form` | How the server encodes the exchange request, `form` or `multipart`. |
| `inference.credentials.exchange.expiry`<br />`CMA_INFERENCE__CREDENTIALS__EXCHANGE__EXPIRY` | `expires_in` | Where the server reads the token’s lifetime. `expires_in` means the earlier of the response’s `expires_in` and the token’s `exp` claim. `jwt_exp` means the `exp` claim alone. |
| `inference.credentials.exchange.headers`<br />File only | None | Extra request headers for the token endpoint, as a map of header name to value. Quote every value, as for `inference.headers`. |
| `inference.credentials.exchange.ca_file`<br />`CMA_INFERENCE__CREDENTIALS__EXCHANGE__CA_FILE` | None | The path of a PEM file with the certificate authorities that the server trusts for the token endpoint. |

## Single sign-on

To set up sign-in, see [Single sign-on](https://platform.claude.com/docs/en/managed-agents/self-hosted/configure).

| Setting<br />Environment variable | Default | Description |
| ----- | ----- | ----- |
| `auth.issuers`<br />File only | None | The OpenID Connect issuers whose tokens the server accepts. See [Issuer entries](https://platform.claude.com/docs/en/managed-agents/self-hosted/configuration-reference#issuer-entries). |
| `auth.refuse_server_api_key`<br />File only | `false` | Whether the server refuses the server API key on every route. `true` needs at least one issuer. Every admin CLI command that takes the key then fails. |

### Issuer entries

Each entry of `auth.issuers` takes these fields:

| Field | Default | Description |
| ----- | ----- | ----- |
| `name` | None | Required. A label for the issuer in log lines. The server also records it as part of the creator of each resource. |
| `issuer_url` | None | Required. The issuer’s URL, exactly as in the `iss` claim of its tokens. The server fetches signing keys from this host and from the `jwks_uri` host that the issuer’s discovery document names. If your network limits outbound connections, admit both hosts. |
| `audiences` | None | Required. The values that a token’s `aud` claim can carry. To accept tokens that an application already holds, list its client ID. Do this only if its tokens go nowhere else, because the server accepts them from anyone who holds one. |
| `roles` | None | A list of `group` and `role` pairs. A group matches exactly, or as a pattern in which `*` stands for any run of characters and `?` for one character. A role is `admin`, `developer`, or `user`. The highest matching role wins. Set `roles`, `default_role`, or both. |
| `default_role` | None | The role of a caller whose groups match no `roles` entry. Set it only if everyone who can get a token for this audience should have access. |
| `subject_claim` | `sub` | The claim that identifies the caller. A name that starts with `/` is a JSON Pointer into nested claims. |
| `stable_subject` | `false` | Applies only if `subject_claim` names a claim other than `sub` or `oid`. Set `true` to confirm that your provider never changes a person’s value of that claim and never gives it to someone else. The server doesn’t check this. With `false`, [agent tokens](https://platform.claude.com/docs/en/managed-agents/self-hosted/configuration-reference#agent-identity) omit the `actor_sub` and `actor_iss` claims. |
| `groups_claim` | `groups` | The claim that lists the caller’s groups. A name that starts with `/` is a JSON Pointer into nested claims. |
| `jwks_file` | None | The path of a JSON Web Key Set file. The server reads signing keys from it and never contacts the issuer. |
| `login_client_id` | None | The client ID of the application that [terminal login](https://platform.claude.com/docs/en/managed-agents/self-hosted/configure#let-developers-log-in-from-a-terminal) uses. Only one issuer can set it. |
| `login_scopes` | `[openid]` | The scopes that the login requests. This field needs `login_client_id`. |

## Secret manager

To set up a store, see [Secret manager](https://platform.claude.com/docs/en/managed-agents/self-hosted/agent-identity#secret-manager).

| Setting<br />Environment variable | Default | Description |
| ----- | ----- | ----- |
| `secret_store.type`<br />`CMA_SECRET_STORE__TYPE` | None | The secret manager that holds vault credentials. The values are `aws_secrets_manager`, `gcp_secret_manager`, `azure_key_vault`, and `hashicorp_vault`. Without it, vault credentials stay in the database. |
| `secret_store.prefix`<br />`CMA_SECRET_STORE__PREFIX` | None | Required with `secret_store.type`. The start of the name of every secret that the server creates. It must end with `/` for `aws_secrets_manager` and `hashicorp_vault`, with `-` or `_` for `gcp_secret_manager`, and with `-` for `azure_key_vault`. |
| `secret_store.region`<br />`CMA_SECRET_STORE__REGION` | None | `aws_secrets_manager` only, and required there. The AWS Region that holds the secrets. |
| `secret_store.project`<br />`CMA_SECRET_STORE__PROJECT` | None | `gcp_secret_manager` only, and required there. The ID of the Google Cloud project that holds the secrets. |
| `secret_store.vault_url`<br />`CMA_SECRET_STORE__VAULT_URL` | None | `azure_key_vault` only, and required there. The key vault’s URL, such as `https://my-vault.vault.azure.net`. |

### HashiCorp Vault

These settings apply only with `secret_store.type: hashicorp_vault`. Set exactly one login method: `token_file`, `kubernetes`, or `approle`.

| Setting<br />Environment variable | Default | Description |
| ----- | ----- | ----- |
| `secret_store.address`<br />`CMA_SECRET_STORE__ADDRESS` | None | Required. The Vault server’s `https://` URL. |
| `secret_store.namespace`<br />`CMA_SECRET_STORE__NAMESPACE` | None | The Vault Enterprise namespace that holds the mount and the login method. |
| `secret_store.mount`<br />`CMA_SECRET_STORE__MOUNT` | `secret` | The path of the KV version 2 secrets engine. |
| `secret_store.ca_cert_file`<br />`CMA_SECRET_STORE__CA_CERT_FILE` | None | The path of a PEM file with the certificate authority that signed Vault’s certificate. |
| `secret_store.token_file`<br />`CMA_SECRET_STORE__TOKEN_FILE` | None | The path of a file with a Vault token that another process, such as Vault Agent, keeps current. |
| `secret_store.kubernetes.role`<br />`CMA_SECRET_STORE__KUBERNETES__ROLE` | None | Required with `kubernetes`. The Vault role that the server logs in as. Bind it to the server’s service account. |
| `secret_store.kubernetes.mount_path`<br />`CMA_SECRET_STORE__KUBERNETES__MOUNT_PATH` | `kubernetes` | Where Vault mounts the Kubernetes login method. |
| `secret_store.kubernetes.service_account_token_file`<br />`CMA_SECRET_STORE__KUBERNETES__SERVICE_ACCOUNT_TOKEN_FILE` | `/var/run/secrets/kubernetes.io/serviceaccount/token` | The path of the service account token that the server presents at each login. |
| `secret_store.approle.role_id`<br />`CMA_SECRET_STORE__APPROLE__ROLE_ID` | None | Required with `approle`. The ID of the AppRole role that the server logs in as. |
| `secret_store.approle.secret_id_file`<br />`CMA_SECRET_STORE__APPROLE__SECRET_ID_FILE` | None | Required with `approle`. The path of a file with the role’s `secret_id`. |
| `secret_store.approle.mount_path`<br />`CMA_SECRET_STORE__APPROLE__MOUNT_PATH` | `approle` | Where Vault mounts the AppRole login method. |

## Agent identity

To set up agent tokens, see [Agent identity](https://platform.claude.com/docs/en/managed-agents/self-hosted/agent-identity#agent-identity). Any setting in this table turns the feature on. The server then needs `agent_identity.issuer` and exactly one place for the signing key: `key_file`, `key_secret`, or `kms_key`.

| Setting<br />Environment variable | Default | Description |
| ----- | ----- | ----- |
| `agent_identity.issuer`<br />`CMA_AGENT_IDENTITY__ISSUER` | None | The `https://` URL that agent tokens carry as their `iss` claim. |
| `agent_identity.key_file`<br />`CMA_AGENT_IDENTITY__KEY_FILE` | None | The path of the PEM private key that signs the tokens. |
| `agent_identity.key_secret`<br />`CMA_AGENT_IDENTITY__KEY_SECRET` | None | The name of the secret that holds the PEM private key in your secret manager, without `secret_store.prefix`. |
| `agent_identity.kms_key.provider`<br />`CMA_AGENT_IDENTITY__KMS_KEY__PROVIDER` | None | The key management service that holds the signing key, `aws_kms` or `gcp_kms`. |
| `agent_identity.kms_key.key`<br />`CMA_AGENT_IDENTITY__KMS_KEY__KEY` | None | Required with `kms_key.provider`. The key’s ARN for `aws_kms`, or the resource name of one key version for `gcp_kms`. |
| `agent_identity.published_key_files`<br />`CMA_AGENT_IDENTITY__PUBLISHED_KEY_FILES` | None | The paths of extra PEM public keys for the key set. Listing a key doesn’t make the server sign with it. The list reaches your web host only after you give it to `export-issuer` and publish its files again. Use this setting when you [rotate the signing key](https://platform.claude.com/docs/en/managed-agents/self-hosted/agent-identity#set-up-the-issuer). |
| `agent_identity.token_lifetime`<br />`CMA_AGENT_IDENTITY__TOKEN_LIFETIME` | `5m` | The time from a token’s `iat` claim to its `exp` claim. A token already sent stays valid until its `exp`. The minimum is `limits.mcp_call_timeout` plus `1m`, and the maximum is `15m`. |
| `agent_identity.jwks_uri`<br />`CMA_AGENT_IDENTITY__JWKS_URI` | `<issuer>/.well-known/jwks.json` | The URL that the issuer’s discovery document gives for the key set. Set it only if you host the key set somewhere other than under the issuer URL. Give it to `export-issuer` too. After each key change, update the key set at every URL that serves your keys. |
| `agent_identity.direct.audiences`<br />File only | None | The receivers that can get a token. Each entry has an `audience` URL and `urls`, the URL prefixes of that receiver’s MCP servers. |
| `agent_identity.actor.enabled`<br />`CMA_AGENT_IDENTITY__ACTOR__ENABLED` | `true` | Whether the server adds the `actor_sub` and `actor_iss` claims to the token of a tool call. `actor_sub` is the subject of the caller that created the session. `actor_iss` is the `issuer_url` of the `auth.issuers` entry that the caller signed in through. Neither claim means that the caller approved the call. |

## Egress gateway

To set up the gateway, see [Environment variable credentials](https://platform.claude.com/docs/en/managed-agents/self-hosted/agent-identity#environment-variable-credentials). Set the other settings in this table only with `egress.gateway_enabled: true`. Without it, the server doesn’t start if any of them is set.

| Setting<br />Environment variable | Default | Description |
| ----- | ----- | ----- |
| `egress.gateway_enabled`<br />`CMA_EGRESS__GATEWAY_ENABLED` | `false` | Whether the server works with the egress gateway and accepts `environment_variable` vault credentials. |
| `egress.allowed_hostnames`<br />`CMA_EGRESS__ALLOWED_HOSTNAMES` | None | The exact public hostnames that sandboxes can reach through the gateway. An entry with no port, such as `api.example.com`, allows port 443 for `https` URLs and port 80 for `http` URLs. An entry with a port, such as `api.example.com:8443`, allows that port alone. |
| `egress.swap_header_names`<br />`CMA_EGRESS__SWAP_HEADER_NAMES` | `Authorization` | The request headers in which the gateway can put a credential’s value. A list of your own replaces the default, so include `Authorization` in it. |
| `egress.gateway_listen`<br />`CMA_EGRESS__GATEWAY_LISTEN` | `:8410` | The address of the server’s second listener, which serves only the gateway. The default listens on every interface. |
| `egress.gateway_key_file`<br />`CMA_EGRESS__GATEWAY_KEY_FILE` | None | Required. The path of a file with the key that the gateway presents to the server. |
| `egress.ca_cert_file`<br />`CMA_EGRESS__CA_CERT_FILE` | None | Required. The path of the PEM certificate of the gateway’s certificate authority. |
| `egress.gateway_proxy_address`<br />`CMA_EGRESS__GATEWAY_PROXY_ADDRESS` | None | Required. The `host:port` at which sandboxes reach the gateway’s proxy port. |

## MCP servers

To allow an MCP server, see [MCP servers for self-hosted Claude Managed Agents](https://platform.claude.com/docs/en/managed-agents/self-hosted/mcp-servers).

| Setting<br />Environment variable | Default | Description |
| ----- | ----- | ----- |
| `mcp.allowed_hostnames`<br />`CMA_MCP__ALLOWED_HOSTNAMES` | None | The exact hostnames of the MCP servers that the server can connect to. Without it, the server connects to none. List a host either alone, which allows every port, or as one `host:port` entry for each port. The server doesn’t start if you list a host both ways. |
| `mcp.private_hostnames`<br />File only | None | The hostnames from `mcp.allowed_hostnames` that can resolve to a private address. |
| `mcp.max_result_bytes`<br />`CMA_MCP__MAX_RESULT_BYTES` | `8388608` (8 MiB) | The most bytes of one MCP tool result that a session keeps. The server drops the rest. The minimum is `1024`. Even with a higher value, the server refuses a response over 8 MiB. |

## Workload authorization grant settings

To set up grants, see [Workload authorization grants](https://platform.claude.com/docs/en/managed-agents/self-hosted/workload-authorization-grants). They also need the [agent identity settings](https://platform.claude.com/docs/en/managed-agents/self-hosted/configuration-reference#agent-identity) and entries in [`mcp.allowed_hostnames`](https://platform.claude.com/docs/en/managed-agents/self-hosted/configuration-reference#mcp-servers).

The file-only setting `agent_identity.wag.authorization_servers` lists the OAuth authorization servers to ask for an agent’s access token. Without it, your server accepts no new vault credential of type `wag`, and calls under a stored one fail. Each entry takes these fields:

| Field | Default | Description |
| ----- | ----- | ----- |
| `issuer` | None | Required. The exact issuer URL in the authorization server’s metadata. |
| `urls` | None | Required. The URL prefixes of the MCP servers that it protects. A prefix matches whole path segments on the same scheme, host, and port. A prefix with no path covers every path. |
| `client_id` | None | The OAuth client ID, if the authorization server needs a registered client. The agent identity signing key authenticates the client, so there’s no client secret. |
| `allowed_step_up_scopes` | None | A list of the values beyond the credential’s scope that an MCP server can request with an `insufficient_scope` error. If the authorization server allows it, any MCP server under the entry can then add them to any agent’s token with no person’s approval. |

## Git repositories

To allow a Git host, see [Git repositories for self-hosted Claude Managed Agents](https://platform.claude.com/docs/en/managed-agents/self-hosted/git-repositories).

| Setting<br />Environment variable | Default | Description |
| ----- | ----- | ----- |
| `git.allowed_hostnames`<br />`CMA_GIT__ALLOWED_HOSTNAMES` | None | The Git hosts that a session’s repositories can be on. Hostnames match exactly, with no wildcards, and an entry doesn’t cover its subdomains. An entry allows port 443, or the one port that it names, as in `git.example.com:8443`. Without this setting, the server accepts no repositories. |
| `git.private_hostnames`<br />File only | None | The hostnames from `git.allowed_hostnames` that resolve to a private address, written without a port. For any other hostname, the server connects only to its public addresses. |
| `git.allowed_push_refs`<br />`CMA_GIT__ALLOWED_PUSH_REFS` | None | The branches that agents can push to, each under `refs/heads/`. An entry that ends in `/` allows every branch under it. Any other entry allows that one branch. Without this setting, agents can’t push. |
| `git.commit_author_name`<br />`CMA_GIT__COMMIT_AUTHOR_NAME` | `Claude` | The author name on the agent’s commits. Set it together with `git.commit_author_email`. |
| `git.commit_author_email`<br />`CMA_GIT__COMMIT_AUTHOR_EMAIL` | `noreply@anthropic.com` | The author email address on the agent’s commits. Set it together with `git.commit_author_name`. |
| `git.max_concurrent_transfers`<br />`CMA_GIT__MAX_CONCURRENT_TRANSFERS` | `32` | The most Git requests that one server carries at once. The minimum is `1`. |
| `git.max_session_transfer_bytes`<br />`CMA_GIT__MAX_SESSION_TRANSFER_BYTES` | `8589934592` (8 GiB) | The most Git traffic, in bytes, that one server carries for one session, uploads and downloads together. The count restarts at zero each time a sandbox picks up the session. At the limit, the server refuses the session’s next Git requests with a `403`. `0` means no limit. Otherwise, the minimum is `1048576`. |
| `git.max_push_bytes`<br />`CMA_GIT__MAX_PUSH_BYTES` | `2147483648` (2 GiB) | The most bytes that one push can send. The minimum is `1048576`. |

These limits apply to Git repositories:

* **Protocols:** The server doesn’t support SSH or Git LFS, and it refuses redirects, such as the one for a renamed repository.
* **Tokens:** The Git host must accept the token as the password of HTTP Basic authentication, under the username `x-access-token`.
* **URLs:** A repository URL has one owner and one repository name, so you can’t use a repository in a GitLab subgroup.
* **Hosts:** For a URL on a host that `git.allowed_hostnames` doesn’t list, the server returns a `400`. The error message says that the URL must be on `github.com`, even if you list other hosts.
* **Pushes:** The server always refuses a push that deletes a branch, or that changes anything other than a branch, such as a tag.

### Skills in repositories

An agent can follow skills in the `.claude/skills` directory of its session’s repositories, so anyone who can commit there can instruct the agent.

| Setting<br />Environment variable | Default | Description |
| ----- | ----- | ----- |
| `git.repository_skills`<br />`CMA_GIT__REPOSITORY_SKILLS` | `true` | Whether the server tells a session’s agent to look for skills in that directory. With `false`, an agent that lists the repository’s files can still find a skill and follow it. |

## Web tools and skills

To turn on the web tools, see [Web tools for self-hosted Claude Managed Agents](https://platform.claude.com/docs/en/managed-agents/self-hosted/web-tools).

| Setting<br />Environment variable | Default | Description |
| ----- | ----- | ----- |
| `web_tools.enabled`<br />`CMA_WEB_TOOLS__ENABLED` | `false` | Whether agents can use the `web_search` and `web_fetch` tools. If you set another `web_tools` setting, the default is `true`. |
| `web_tools.allowed_domains`<br />`CMA_WEB_TOOLS__ALLOWED_DOMAINS` | None | The only domains that agents can read through the web tools. An entry covers its subdomains. |
| `web_tools.blocked_domains`<br />`CMA_WEB_TOOLS__BLOCKED_DOMAINS` | None | Domains that no agent can read through the web tools. Set this or `web_tools.allowed_domains`, not both. |
| `web_tools.max_content_tokens`<br />`CMA_WEB_TOOLS__MAX_CONTENT_TOKENS` | None | The most tokens of one fetched page that `web_fetch` returns to the model. |
| `skills.max_name_chars`<br />`CMA_SKILLS__MAX_NAME_CHARS` | `64` | The longest `name` that a `SKILL.md` file can have. The maximum is `255`. |
| `skills.max_description_chars`<br />`CMA_SKILLS__MAX_DESCRIPTION_CHARS` | `1024` | The longest `description` that a `SKILL.md` file can have. |

## Dynamic workflows

To limit, end, or turn off workflow runs, see [Dynamic workflows for self-hosted Claude Managed Agents](https://platform.claude.com/docs/en/managed-agents/self-hosted/dynamic-workflows).

| Setting<br />Environment variable | Default | Description |
| ----- | ----- | ----- |
| `workflows.enabled`<br />`CMA_WORKFLOWS__ENABLED` | `true` | Whether agents can start workflow runs. Before you set `false`, read [Turn off dynamic workflows](https://platform.claude.com/docs/en/managed-agents/self-hosted/dynamic-workflows#turn-off), because agents that have workflows then can’t start sessions. |
| `workflows.max_agents_per_run`<br />`CMA_WORKFLOWS__MAX_AGENTS_PER_RUN` | `1000` | The most agents that one run can start in total. A run that requests more ends in an error. The minimum is `1`. The maximum is `10000` with `store.backend: postgres` and `2000` with `memory`. |
| `workflows.max_live_threads_per_run`<br />`CMA_WORKFLOWS__MAX_LIVE_THREADS_PER_RUN` | `64` | The most agents that one run can have at once. The others wait. The minimum is `1`. The maximum is `2000` with `store.backend: postgres` and `128` with `memory`. |
| `workflows.max_live_threads`<br />`CMA_WORKFLOWS__MAX_LIVE_THREADS` | `128` | The most agents that all of one session’s runs can have at once. They don’t count toward `limits.max_live_subagent_threads`. The range is the same as for `workflows.max_live_threads_per_run`. |
| `workflows.max_open_runs`<br />`CMA_WORKFLOWS__MAX_OPEN_RUNS` | `10` | The most runs that one session can have open. At the limit, the server refuses to start another. The minimum is `1`, and the maximum is `10`. |

## File store

To set up a file store, see [Files API for self-hosted Claude Managed Agents](https://platform.claude.com/docs/en/managed-agents/self-hosted/files).

| Setting<br />Environment variable | Default | Description |
| ----- | ----- | ----- |
| `files.store.backend`<br />`CMA_FILES__STORE__BACKEND` | None | Where the server keeps the contents of files. Without it, the Files API is off. The values are `azure`, `gcs`, `s3`, and `directory`. The first three need `store.backend: postgres`, and `directory` is for servers on one host. |
| `files.store.azure.account`<br />`CMA_FILES__STORE__AZURE__ACCOUNT` | None | `azure` only. The storage account. |
| `files.store.azure.container`<br />`CMA_FILES__STORE__AZURE__CONTAINER` | None | `azure` only. The container in that storage account. |
| `files.store.gcs.bucket`<br />`CMA_FILES__STORE__GCS__BUCKET` | None | `gcs` only. The name of the bucket. |
| `files.store.s3.bucket`<br />`CMA_FILES__STORE__S3__BUCKET` | None | `s3` only. The name of the bucket. |
| `files.store.s3.region`<br />`CMA_FILES__STORE__S3__REGION` | The value of `AWS_REGION` | `s3` only. The bucket’s AWS Region. Required unless `AWS_REGION` is set. |
| `files.store.directory.path`<br />`CMA_FILES__STORE__DIRECTORY__PATH` | None | `directory` only. The path of an existing directory. |

## Limits, timeouts, and scheduling

| Setting<br />Environment variable | Default | Description |
| ----- | ----- | ----- |
| `limits.max_active_sessions`<br />`CMA_LIMITS__MAX_ACTIVE_SESSIONS` | `64` | `store.backend: memory` only. The most sessions that run a turn at once. `0` means no limit. |
| `limits.max_live_subagent_threads`<br />`CMA_LIMITS__MAX_LIVE_SUBAGENT_THREADS` | `25` | The most subagent threads that one session can hold at once. A thread counts until it’s archived or terminated, so an idle thread counts. At the limit, the agent can’t start another subagent. The minimum is `1`, and the maximum is `4000`. |
| `limits.max_streams_per_session`<br />`CMA_LIMITS__MAX_STREAMS_PER_SESSION` | `64` | The most event streams that clients can have open on each server for one session and its threads. At the limit, opening another returns a `429` error. `0` means no limit. |
| `scheduler.max_concurrent_turns`<br />`CMA_SCHEDULER__MAX_CONCURRENT_TURNS` | `128` | `store.backend: postgres` only. The most turns that one server runs at once. The minimum is `1`. The server keeps extra slots for subagent turns alone. Their number is a quarter of this value, and at least `4`. With the default, one server can run 128 turns plus 32 subagent turns. Workflow agents have a separate limit of the same size as this setting. |
| `scheduler.claim_poll_interval`<br />`CMA_SCHEDULER__CLAIM_POLL_INTERVAL` | `1s` | `store.backend: postgres` only. How often a server with a free turn slot looks in the database for waiting work. The minimum is `50ms`. |
| `scheduler.sandbox_claim`<br />`CMA_SCHEDULER__SANDBOX_CLAIM` | `immediate` | When a worker can start a session’s sandbox. `immediate` means as soon as the session is created, so the first tool call waits least. `tool_call` means at the session’s first tool call that needs the sandbox, so a session that makes none uses no sandbox. |
| `limits.event_stream_idle_timeout`<br />`CMA_LIMITS__EVENT_STREAM_IDLE_TIMEOUT` | `10m` | How long a client’s event stream can go without an event before the server closes it. The value must be greater than zero. |
| `limits.model_call_timeout`<br />`CMA_LIMITS__MODEL_CALL_TIMEOUT` | `20m` | How long one model call can run, retries included, before the server cancels it. |
| `limits.stream_idle_timeout`<br />`CMA_LIMITS__STREAM_IDLE_TIMEOUT` | `5m` | How long a model call’s response can deliver nothing before the server gives up that attempt. |
| `limits.mcp_call_timeout`<br />`CMA_LIMITS__MCP_CALL_TIMEOUT` | `4m` | How long one MCP tool call can run before the server gives it up. |

### Session size

Two limits can permanently end a very long or large session. If you change either one from its default, use at least 1 MiB.

| Setting<br />Environment variable | Default | Description |
| ----- | ----- | ----- |
| `limits.max_event_read_bytes`<br />`CMA_LIMITS__MAX_EVENT_READ_BYTES` | `0` (based on memory) | The most bytes of one thread’s events that the server reads into memory. If a turn reads a larger thread, the session ends. |
| `limits.max_model_request_bytes`<br />`CMA_LIMITS__MAX_MODEL_REQUEST_BYTES` | `67108864` (64 MiB) | The most bytes of messages that one model call can hold. If dropping images and PDFs and then summarizing doesn’t make the messages fit, the session ends. Raise this limit only for a model gateway that accepts larger calls. |

By default, `limits.max_event_read_bytes` depends on the container’s memory limit. The startup log’s `event read limit` line shows the value in effect.

Raising only the setting can make a server run out of memory. For longer sessions, raise the memory limit instead. A 6 GiB memory limit gives a read limit of 1 GiB, and 10 GiB gives 2 GiB.

<Tabs>
  <Tab title="Docker Compose">
    By default, the `cma-server` container has no memory limit, which gives a read limit of 512 MiB. To raise the read limit:

    1. In `docker-compose.yml`, give the `cma-server` service a memory limit of 6 GiB or more.

    2. Wait for sessions to go idle and for their [sandboxes to stop](https://platform.claude.com/docs/en/managed-agents/self-hosted/sandbox-files#how-long-files-last), so that you don’t interrupt sessions or lose unsaved memories.

    3. In a terminal with no `ANTHROPIC_`, `CMA_`, `SSL_CERT_`, or proxy variables set, run the following command. Use the same `COMPOSE_FILE` value or `-f` options that started the stack:

       ```bash
       docker compose up -d --force-recreate cma-server
       ```

    4. Check that `docker compose ps cma-server` shows `healthy`.
  </Tab>

  <Tab title="Kubernetes">
    Raise the chart’s `server.resources.limits.memory` from its default of 6 GiB. If you set `server.goMemLimit`, raise that too. Then, [apply the change](https://platform.claude.com/docs/en/managed-agents/self-hosted/configuration-reference#apply-a-change-to-the-settings-file).
  </Tab>
</Tabs>

## Models and compaction

| Setting<br />Environment variable | Default | Description |
| ----- | ----- | ----- |
| `models.settings`<br />File only | None | Changes to the server’s built-in model catalog, keyed by model ID. See [Model entries](https://platform.claude.com/docs/en/managed-agents/self-hosted/configuration-reference#model-entries). |
| `compaction.triggers`<br />File only | About 90% of each model’s context window | The context size, in tokens, at which a turn on a model compacts its history, keyed by model ID. The minimum is `50000`. Each model must support compaction. |

### Model entries

Each entry of `models.settings` changes a model in the catalog or adds one. For a model in the catalog, a field that you leave out keeps its built-in value.

| Field | Description |
| ----- | ----- |
| `fast_supported` | Whether the model accepts `speed: "fast"`. Required for a model that you add, unless its ID is a known model’s ID followed by a hyphen and more text. |
| `inference_geo_supported` | Whether the model accepts `inference_geo`. |
| `forced_tool_choice_supported` | Whether the model accepts a request that forces it to call one tool. The server sends such a request only to run a `web_search` or `web_fetch` call. With `false`, it never forces a tool on this model. |
| `system_message_supported` | Whether sessions on the model accept `system.message` events. Set `true` only after you confirm that your inference provider accepts a message with the `system` role on this model. If the provider refuses it, every later turn of a session that received the event fails, even after you set `false`. |
| `effort_supported` | Whether the model accepts an effort level. |
| `effort_levels` | The effort levels that the model accepts, from `low`, `medium`, `high`, `xhigh`, and `max`. Required with `effort_supported: true` on a model with no built-in levels. |
| `effort_default` | The effort level of a session whose agent names none. It must be one of `effort_levels`. Required with `effort_supported: true` on a model with no built-in default. |
| `thinking` | The thinking mode that the server requests, `enabled` or `adaptive`. |
| `thinking_budget` | The thinking budget, in tokens, that the server sends with `thinking: enabled`. |
| `max_tokens` | The `max_tokens` value of each model call, which can’t exceed the model’s output limit. For a model that you add, the default is `64000`, unless its ID is a known model’s ID followed by a hyphen and more text. |

### Prices

The server uses these prices to compute a session’s cost for [session budgets](https://platform.claude.com/docs/en/managed-agents/budgets). In the settings file, put each price in quotes.

| Setting<br />Environment variable | Default | Description |
| ----- | ----- | ----- |
| `pricing.models`<br />File only | Anthropic’s list prices as of your server’s release | A map of model ID to its `input` and `output` prices, in US dollars per million tokens. Models that you omit keep their defaults. |
| `pricing.session_runtime_per_hour`<br />`CMA_PRICING__SESSION_RUNTIME_PER_HOUR` | `"0"` | The price in US dollars per hour that a session runs. |

You can’t give a session a budget if any of its models has no price. If an ID that you added or mapped doesn’t start with a known model’s ID, give it a price:

```yaml
pricing:
  models:
    acme-sonnet:
      input: "3"
      output: "15"
```

## Console on your server

| Setting<br />Environment variable | Default | Description |
| ----- | ----- | ----- |
| `console.serve`<br />`CMA_CONSOLE__SERVE` | `true` | Whether to serve the [console on your server](https://platform.claude.com/docs/en/managed-agents/self-hosted/console). |