---
title: Email
url: https://platform.claude.com/docs/en/managed-agents/self-hosted/email
description: Connect your self-hosted Claude Managed Agents server to an SMTP server so that it can send risk detection alerts and tell you when it pauses an agent.
---

<Note>
  To request access to self-hosted Claude Managed Agents, contact your Anthropic account team. If you belong to a Claude Console organization that already has access, [sign in to the Claude Console](https://platform.claude.com) and switch to that organization. Then reload this page.
</Note>

[Risk detection](https://platform.claude.com/docs/en/managed-agents/self-hosted/risk-detection) emails you when a daily check finds new high-risk sessions and when it pauses an agent. Set up email once, on the server, before you turn on risk detection.

## Before you begin

* **A self-hosted Claude Managed Agents release that includes risk detection:** [Upgrade every server](https://platform.claude.com/docs/en/managed-agents/self-hosted/upgrade) first.
* **An SMTP server:** It must offer STARTTLS with a certificate that your server trusts. You can [trust your own certificate authority](https://platform.claude.com/docs/en/managed-agents/self-hosted/email#trust-your-own-certificate-authority). Your server must reach it directly on port 587 unless you set [another port](https://platform.claude.com/docs/en/managed-agents/self-hosted/email#email-settings).

## Set up email

1. Add your SMTP server to the [settings file](https://platform.claude.com/docs/en/managed-agents/self-hosted/configuration-reference#where-settings-go). Every email goes to all the addresses in `recipients`, and each recipient sees the others. The emails link to the address in `console.url`.

   ```yaml
   mail:
     host: smtp.example.com
     from: cma-server@example.com
     recipients:
       - alerts@example.com
     username: mailer
   console:
     url: https://cma.example.com
   ```

   If the file already has a `console` section, add `url` to it. The server doesn’t start if the file has two `console` sections. On Kubernetes, put the settings under `config` in your existing `server` block. Helm keeps only the last of two blocks with the same name and shows no error. With the quickstart’s mock sign-in provider, the file is `compose.config.oidc.yaml`.

2. Set the password as `CMA_MAIL__PASSWORD` in the server’s environment. If the SMTP server needs no sign-in, remove `username` and set no password.

   <Tabs>
     <Tab title="Docker Compose">
       Add the password to `.env` in single quotes. Write a single quote in the password as `\'`. The password can’t have a backslash at the end or right before a single quote.

       ```text wrap
       CMA_MAIL__PASSWORD='your-password'
       ```
     </Tab>

     <Tab title="Kubernetes">
       To keep the password out of your shell history, run this command on its own, type the password, and press Enter:

       ```bash
       IFS= read -rs SMTP_PASSWORD
       ```

       Then, add it to the `cma-server-keys` Secret with this command, which keeps the Secret’s other keys. If `server.secretName` is set, use that name instead. If your values file has `earlierNames: true`, find the names to use on this page in [Earlier object and command names](https://platform.claude.com/docs/en/managed-agents/self-hosted/upgrade/special-cases#object-names).

       ```bash
       [ -n "$SMTP_PASSWORD" ] && printf '{"data":{"CMA_MAIL__PASSWORD":"%s"}}' "$(printf %s "$SMTP_PASSWORD" | base64 | tr -d '\n')" \
         | kubectl -n cma-server patch secret cma-server-keys --type merge --patch-file /dev/stdin
       unset SMTP_PASSWORD
       ```

       The command prints `patched` when it works.
     </Tab>
   </Tabs>

3. Restart the server. A restart fails a check that is running.

   <Tabs>
     <Tab title="Docker Compose">
       Use a terminal with no `ANTHROPIC_`, `CMA_`, `SSL_CERT_`, or proxy variables set. Use the same `COMPOSE_FILE` value or `-f` options that started the stack.

       Run `docker compose up -d --force-recreate cma-server`, and check that `docker compose ps cma-server` shows `healthy`. If it doesn’t, run `docker compose logs migrate cma-server`.
     </Tab>

     <Tab title="Kubernetes">
       Follow [Apply a change to the settings file](https://platform.claude.com/docs/en/managed-agents/self-hosted/configuration-reference#apply-a-change-to-the-settings-file).
     </Tab>
   </Tabs>

## Check the result

Send a test email to each recipient. Replace `user@example.com` with the address.

<Tabs>
  <Tab title="Docker Compose">
    On an Arm host, replace `linux_amd64` with `linux_arm64`.

    ```bash
    docker compose exec cma-server /opt/cma-server/bin/linux_amd64/cma-server check-mail \
      -config /etc/cma-server/config.yaml -to user@example.com
    ```
  </Tab>

  <Tab title="Kubernetes">
    ```bash
    kubectl -n cma-server exec deployment/cma-server -- /usr/local/bin/cma-server check-mail \
      -config /etc/cma-server/config.yaml -to user@example.com
    ```
  </Tab>
</Tabs>

The command says whether the SMTP server accepted the email. If it fails, see [Settings errors](https://platform.claude.com/docs/en/managed-agents/self-hosted/risk-detection/troubleshooting#settings-errors). To confirm that the servers use the settings, find `risk detection digest email: on` in the startup log.

Then, [turn on risk detection for your agents](https://platform.claude.com/docs/en/managed-agents/self-hosted/risk-detection/setup).

## Technical details

### Trust your own certificate authority

* **Docker Compose:** If `.env` already sets `SSL_CERT_FILE`, add the certificate to that file. Otherwise, save it beside `docker-compose.yml` as `ca.pem`, and run `chmod go+r ca.pem`. Uncomment the mount to `/etc/cma-server/ca.pem` in `docker-compose.yml`, and set `SSL_CERT_FILE=/etc/cma-server/ca.pem` in `.env`. If the `cma-server` service has its own `volumes:` list, add the mount there too. At each upgrade, copy `ca.pem` and repeat the `docker-compose.yml` edits before you start the new stack.
* **Kubernetes:** If `server.trustedCA.configMapName` is set, add the certificate to that ConfigMap’s `ca.pem` because other connections can use it. Otherwise, run `kubectl -n cma-server create configmap cma-trusted-ca --from-file=ca.pem`, and set that value to `cma-trusted-ca`.

Then, restart the server as in [Set up email](https://platform.claude.com/docs/en/managed-agents/self-hosted/email#set-up-email).

### Email settings

For what each label in this table means, see [How to read the tables](https://platform.claude.com/docs/en/managed-agents/self-hosted/configuration-reference#how-settings-work). On Docker Compose and Kubernetes, put every setting except the password in the settings file. If you set any `mail` setting other than the password, the server doesn’t start without the three required ones.

| Setting<br />Environment variable | Default | Description |
| ----- | ----- | ----- |
| `mail.host`<br />`CMA_MAIL__HOST` | None | Required. The hostname or IP address of the SMTP server with no port. The SMTP server’s certificate must match it. On Docker Compose, use the full hostname. |
| `mail.port`<br />`CMA_MAIL__PORT` | `587` | The port of the SMTP server. Your server connects only with STARTTLS, and it doesn’t start if you set `465`. |
| `mail.from`<br />`CMA_MAIL__FROM` | None | Required. The address that the emails come from. It can’t include a display name. |
| `mail.recipients`<br />`CMA_MAIL__RECIPIENTS` | None | Required. The addresses that get every alert, each with no display name. |
| `mail.username`<br />`CMA_MAIL__USERNAME` | None | The name that your server signs in to the SMTP server with. Set both this and `mail.password`, or set neither. With only one, your server can’t send email. For when it also doesn’t start, see the [risk detection settings](https://platform.claude.com/docs/en/managed-agents/self-hosted/risk-detection/settings-and-limits#settings). |
| `mail.password`<br />`CMA_MAIL__PASSWORD`<br />Environment only | None | The password for `mail.username`. |
| `console.url`<br />`CMA_CONSOLE__URL` | None | The address where people open the [console on your server](https://platform.claude.com/docs/en/managed-agents/self-hosted/console). It must use `https` and have no path. Plain `http` works only for a loopback address or `localhost`. The alerts link to it, and without it they have no link. |