---
title: Feature support by inference provider
url: https://platform.claude.com/docs/en/managed-agents/self-hosted/inference-provider/feature-support
description: Check which inference providers support web tools, inference regions, model fallback, and fast mode in self-hosted Claude Managed Agents.
---

<Note>
  To request access to self-hosted Claude Managed Agents, contact your Anthropic account team. If you belong to a Claude Console organization that already has access, [sign in to the Claude Console](https://platform.claude.com) and switch to that organization. Then reload this page.
</Note>

Some features of self-hosted Claude Managed Agents depend on the [inference provider](https://platform.claude.com/docs/en/managed-agents/self-hosted/inference-provider) that answers your server’s model calls. Check them before you choose or switch providers, because a missing feature doesn’t always cause an error.

This page names providers by their `inference.provider` value: `anthropic` (the Claude API), `bedrock`, `vertex`, `foundry`, or `gateway` (your own model gateway, which also has a [`format` setting](https://platform.claude.com/docs/en/managed-agents/self-hosted/configuration-reference#model-gateway)). Support can also vary by model and region, so check your provider’s documentation too.

## Web tools

After you [turn on web tools](https://platform.claude.com/docs/en/managed-agents/self-hosted/web-tools#turn-on-web-tools), each tool is available with these providers:

| Tool | Supported providers |
| ----- | ----- |
| `web_search` | `anthropic`, `vertex`, `foundry`, and `gateway` with the `anthropic-messages` format |
| `web_fetch` | `anthropic`, `foundry`, and `gateway` with the `anthropic-messages` format |

With any other provider or format, agents run without the tool. You get no error, and the agent’s definition still lists the tool. To give those agents web access, use a [custom tool](https://platform.claude.com/docs/en/managed-agents/tools#custom-tools) or an [MCP server](https://platform.claude.com/docs/en/managed-agents/self-hosted/mcp-servers).

## Inference region

With `anthropic`, an agent can [pin the region where inference runs](https://platform.claude.com/docs/en/managed-agents/agent-setup#pin-the-inference-geo) by setting `inference_geo` (java, php: `inferenceGeo`; csharp, go: `InferenceGeo`). With any other provider, your server refuses requests that set the field.

<Warning>
  Before you switch from `anthropic`, check that the new provider runs in the region that your agents pin. Existing agents keep running and still show their region, but your server ignores it without warning.
</Warning>

## Model fallback

With `anthropic`, another Claude model can answer a request that a safety classifier declines. Your server requests this [server-side fallback](https://platform.claude.com/docs/en/build-with-claude/refusals-and-fallback/server-side-fallback) by default, except for agents that pin a region. Anthropic chooses the fallback model, which might be less capable than the agent’s own.

No event reports a fallback. If a fallback model wrote the latest reply, retrieving the session shows that model’s ID in place of the agent’s own.

To allow only the models that your agents name, set `inference.model_fallback` to `false` and [apply the change](https://platform.claude.com/docs/en/managed-agents/self-hosted/configuration-reference#apply-a-change-to-the-settings-file). A declined request then ends the turn with a refusal, as it does with every other provider. Remove the setting before you switch providers, because only `anthropic` accepts it.

## Fast mode

An agent requests [fast mode](https://platform.claude.com/docs/en/build-with-claude/fast-mode) by setting `speed` (csharp, go: `Speed`) to `"fast"`. Leave the field out unless both of these are true:

* **Your server accepts fast mode for the model:** Otherwise, saving the agent fails with `fast speed not supported for model`. If your server stops accepting it, such as after a provider switch, existing agents run at standard speed with no error.
* **Your provider serves the model in fast mode:** Otherwise, you can save the agent, but its turns can fail.

### Models that accept fast mode

With `anthropic` or a model gateway that uses the `anthropic-messages` format, your server accepts fast mode for these models by default:

* Claude Fable 5.2
* Claude Opus 5.5
* Claude Opus 5

Claude Opus 4.6 also accepts the setting but [runs at standard speed](https://platform.claude.com/docs/en/build-with-claude/fast-mode#checking-which-speed-was-used). Your server refuses it for Claude Opus 4.8, as the Claude API does.

With `bedrock` or with a model gateway in any other format, fast mode is off by default. If your provider serves it for a model, set `fast_supported` to `true` in that [model’s entry](https://platform.claude.com/docs/en/managed-agents/self-hosted/configuration-reference#model-entries). Fast mode is not available with `vertex`.

### Fast mode on Microsoft Foundry

With `foundry`, fast mode is a separate model. Every request to that model runs in fast mode and costs more than the standard price. Don’t set `fast_supported` on the standard `claude-opus-5-5` model, or every turn fails for agents that request fast mode.

To run Claude Opus 5.5 in fast mode, follow these steps:

1. In Microsoft Foundry, deploy the `claude-opus-5-5-fast` model under that name.

2. Add the model’s ID to your [settings file](https://platform.claude.com/docs/en/managed-agents/self-hosted/configuration-reference#where-settings-go) and [apply the change](https://platform.claude.com/docs/en/managed-agents/self-hosted/configuration-reference#apply-a-change-to-the-settings-file):

   ```yaml
   models:
     settings:
       claude-opus-5-5-fast: {}
   ```

3. Set each agent’s model to `claude-opus-5-5-fast` and leave out `speed` (csharp, go: `Speed`).

## Other features

Custom tools, MCP tools, and the tools that your workers run are available with every provider.

[Async tools](https://platform.claude.com/docs/en/managed-agents/async-tools) are available with `anthropic`, `bedrock`, `vertex`, and `foundry`. With `gateway` or in AWS GovCloud, leave out `async_tools` (java, php: `asyncTools`; csharp, go: `AsyncTools`) when you create a session.

If you plan to use risk detection, check your provider against the [risk detection availability details](https://platform.claude.com/docs/en/managed-agents/self-hosted/risk-detection/settings-and-limits#availability-details).

## Next steps

<CardGroup cols={2}>
  <Card title="Inference provider" icon="cloud" href="https://platform.claude.com/docs/en/managed-agents/self-hosted/inference-provider">
    Connect your server to a cloud provider or model gateway.
  </Card>
</CardGroup>