---
title: Inference provider
url: https://platform.claude.com/docs/en/managed-agents/self-hosted/inference-provider
description: Send model calls from your self-hosted Claude Managed Agents server to Amazon Bedrock, Claude Models on Google Cloud (Google managed), Microsoft Foundry, or a model gateway that you run, instead of the Claude API.
---

<Note>
  To request access to self-hosted Claude Managed Agents, contact your Anthropic account team. If you belong to a Claude Console organization that already has access, [sign in to the Claude Console](https://platform.claude.com) and switch to that organization. Then reload this page.
</Note>

By default, your server sends model calls to the Claude API. This page shows how to send them to a cloud provider, or to a model gateway that you run. To change the provider:

1. Put the sample from your provider’s section of this page in the server’s [settings file](https://platform.claude.com/docs/en/managed-agents/self-hosted/configuration-reference#where-settings-go).
2. Give the server the provider’s credential, as the same section shows.
3. [Restart your servers](https://platform.claude.com/docs/en/managed-agents/self-hosted/configuration-reference#apply-a-change-to-the-settings-file). On Docker Compose, if step 2 changed `.env` or `docker-compose.yml`, run `docker compose up -d` instead, because a restart doesn’t reread them.
4. [Check the provider](https://platform.claude.com/docs/en/managed-agents/self-hosted/inference-provider#check-the-provider).

The `inference.provider` setting takes these values:

| `inference.provider` | Model calls go to | The server authenticates with |
| ----- | ----- | ----- |
| `anthropic` (default) | The Claude API | `ANTHROPIC_API_KEY` |
| `bedrock` | Amazon Bedrock | Your AWS credential |
| `vertex` | Claude Models on Google Cloud (Google managed) | Google Application Default Credentials |
| `foundry` | Microsoft Foundry | A Foundry API key, or Microsoft Entra ID |
| `gateway` | A model gateway that you run | A key or token that your gateway accepts |

Under every value except `anthropic`, the server needs no Claude API key. It ignores `ANTHROPIC_API_KEY`, `ANTHROPIC_AUTH_TOKEN`, and `ANTHROPIC_BASE_URL`. The one exception is a [model gateway](https://platform.claude.com/docs/en/managed-agents/self-hosted/inference-provider#model-gateway) whose key you tell the server to read from one of those variables.

Agents name models by their Claude API IDs, such as `claude-opus-5-6`. The server translates the ID, so an agent definition works unchanged under any provider that serves that model. If the model is newer than your server’s release, you might need to [add it to the server’s settings](https://platform.claude.com/docs/en/managed-agents/self-hosted/inference-provider#use-a-newer-model).

Some tools and agent settings depend on the provider. Before you choose one, check [Feature support by inference provider](https://platform.claude.com/docs/en/managed-agents/self-hosted/inference-provider/feature-support).

## Give the server a cloud credential

How a cloud provider’s credential reaches the server depends on your install:

* **Docker Compose:** [Pass each variable and file to the server](https://platform.claude.com/docs/en/managed-agents/self-hosted/configuration-reference#pass-a-credential-to-the-compose-stack).
* **Kubernetes:** The server chart passes no AWS, Google Cloud, or Azure variables, so use your cloud’s workload identity. Create a service account with your cloud’s workload identity annotation, and set `server.serviceAccountName` to its name. The chart’s `values.yaml` names the annotation. On Azure Kubernetes Service, also set `server.azureWorkloadIdentity` to `true`.

## Amazon Bedrock

```yaml
inference:
  provider: bedrock
  region: us-east-1
  #model_id_prefix: global.anthropic.
  #model_id_overrides:
  #  claude-opus-5-6: us.anthropic.claude-opus-5-6
```

The server signs its calls with whatever the AWS SDK’s default credential chain finds on the host. That can be a task role or a pod identity. On a workstation, it can be `AWS_PROFILE` or `AWS_ACCESS_KEY_ID`.

Enable the models that you use in the account. The AWS identity that the server signs with needs these permissions:

* `bedrock:InvokeModel` and `bedrock:InvokeModelWithResponseStream` on the models and inference profiles that you use.
* `bedrock:ListFoundationModels` and `bedrock:ListInferenceProfiles` on resource `*`. The server reads Amazon Bedrock’s model lists, so that agents can use a model that’s newer than your server’s release. To skip this, set `inference.list_models` to `false`.

By default, the server puts `us.anthropic.` before each model ID, which names a cross-region inference profile. To use another family of profiles, uncomment `model_id_prefix`.

## Claude Models on Google Cloud (Google managed)

```yaml
inference:
  provider: vertex
  region: us-east5
  project_id: my-project
  #model_id_overrides:
  #  claude-haiku-4-5: claude-haiku-4-5@20251001
```

`region` is required. It is a location of Google Cloud’s Agent Platform that offers the models you use, or `global`. `project_id` is the project that the calls are made in and billed to.

The server uses Google Application Default Credentials: the file that `GOOGLE_APPLICATION_CREDENTIALS` names, or the service account that Compute Engine, Cloud Run, or GKE attaches. That identity needs the `roles/aiplatform.user` role on the project. The project needs the `aiplatform.googleapis.com` API and the Claude models you use enabled.

## Microsoft Foundry

```yaml
inference:
  provider: foundry
  foundry:
    resource: my-resource
  #model_id_overrides:
  #  claude-opus-5-6: team-a-opus
```

`resource` is the name of your Foundry resource, the first part of its hostname: `<resource>.services.ai.azure.com`.

The credential comes from the server’s environment:

* **A Foundry API key:** Set `ANTHROPIC_FOUNDRY_API_KEY`. In the Compose stack, [pass the variable to the server](https://platform.claude.com/docs/en/managed-agents/self-hosted/configuration-reference#pass-a-credential-to-the-compose-stack). On Kubernetes, put it in the `cma-server-upstream` Secret. With `earlierNames: true` in your server values file, the Secret has another name. Find it in [Earlier object and command names](https://platform.claude.com/docs/en/managed-agents/self-hosted/upgrade/special-cases#object-names).
* **Microsoft Entra ID:** Leave `ANTHROPIC_FOUNDRY_API_KEY` unset. The server then gets a token for a service principal, a workload identity on Azure Kubernetes Service, or a managed identity. The identity needs an Azure role on the Foundry resource that allows calls to its model deployments. For a service principal, set `AZURE_TENANT_ID`, `AZURE_CLIENT_ID`, and `AZURE_CLIENT_SECRET`.

A request to Foundry names a deployment, and the server sends the model ID as the deployment name. If a deployment has another name, map it with [`model_id_overrides`](https://platform.claude.com/docs/en/managed-agents/self-hosted/inference-provider#map-a-model-id-that-differs).

## Map a model ID that differs

Your cloud account can have a model under a different ID from the one that the server sends. In that case, uncomment the `model_id_overrides` lines in that provider’s sample, and map the Claude API ID to your account’s ID. Both IDs must name the same model, because the server builds each request for the model that the agent names.

## Model gateway

First check which requests your gateway accepts:

* **The same requests as the Claude API, with one long-lived credential:** Keep the default provider. Set `ANTHROPIC_BASE_URL` to the gateway’s address, and set `ANTHROPIC_API_KEY` or `ANTHROPIC_AUTH_TOKEN` to the credential that the gateway expects.

  * If you use `ANTHROPIC_AUTH_TOKEN`, remove `ANTHROPIC_API_KEY` in the same change. Otherwise, the server sends that key to the gateway instead. The key is in `.env` on Docker Compose. On Kubernetes, it’s in the `cma-server-upstream` Secret. If your server values file has `earlierNames: true`, find the Secret’s name in [Earlier object and command names](https://platform.claude.com/docs/en/managed-agents/self-hosted/upgrade/special-cases#object-names).
  * On Docker Compose, set these variables in `.env`, not in your shell. Your shell’s values override the ones in `.env`, so put `env -u ANTHROPIC_BASE_URL -u ANTHROPIC_API_KEY -u ANTHROPIC_AUTH_TOKEN` in front of each `docker compose` command.

* **The same requests as the Claude API, but with short-lived tokens, a credential in another header, or its own model IDs:** Set `inference.provider` to `gateway` and `inference.gateway.format` to `anthropic-messages`.

* **Amazon Bedrock’s InvokeModel format:** Set `inference.provider` to `gateway` and `inference.gateway.format` to `bedrock-invoke`.

* **The `rawPredict` format of Claude Models on Google Cloud (Google managed):** Set `inference.provider` to `gateway` and `inference.gateway.format` to `vertex-raw-predict`.

Before you restart your servers, configure your gateway to handle model calls as follows:

* **Thinking:** In Claude API requests, forward the whole `anthropic-beta` header and the `thinking.block_binding` request field. They let models keep their [earlier thinking](https://platform.claude.com/docs/en/managed-agents/self-hosted/configuration-reference#earlier-thinking).
* **Streaming:** Pass on streamed replies as they arrive, or [long replies can fail](https://platform.claude.com/docs/en/managed-agents/self-hosted/troubleshooting#long-replies-fail).
* **Caching:** Add no [`cache_control` breakpoints](https://platform.claude.com/docs/en/build-with-claude/prompt-caching) if you keep the default provider. Add at most one if you use the `gateway` provider. If your gateway adds more, some turns can fail.

This sample sets `inference.provider` to `gateway` and `inference.gateway.format` to `bedrock-invoke` for a gateway that takes one long-lived key. Put the key in an environment variable and name the variable, never the value:

```yaml
inference:
  provider: gateway
  gateway:
    url: "https://llm-gateway.example.com/v1/model/{model}/invoke"
    format: bedrock-invoke
    # Quote every model_map value.
    model_map:
      claude-opus-5-6: "us.anthropic.claude-opus-5-6"
      claude-sonnet-5: "us.anthropic.claude-sonnet-5"
  credentials:
    supplier: env
    env: { var: LLM_GATEWAY_KEY }
    send_as: { header: x-api-key }
```

* `url` is the gateway’s model route. `{model}` marks where the model ID goes. The URL must be `https://` and end in `/invoke`.

* `model_map` maps each model ID that an agent can name to the ID that the gateway expects. The server refuses a model that has no entry.

* `send_as` names the header that carries the key. Without it, the server sends `Authorization: Bearer <key>`.

* In the Compose stack, [pass the variable](https://platform.claude.com/docs/en/managed-agents/self-hosted/configuration-reference#pass-a-credential-to-the-compose-stack) to the server.

* On Kubernetes, put the key in the `cma-server-upstream` Secret before you run `helm install` or `helm upgrade`, because a new server pod doesn’t start while the Secret lacks it:

  * With `earlierNames: true` in your server values file, the Secret has another name. Find it in [Earlier object and command names](https://platform.claude.com/docs/en/managed-agents/self-hosted/upgrade/special-cases#object-names).
  * Store the key under the name that `env` gives. In this sample, that’s `LLM_GATEWAY_KEY`. The server chart then passes that variable to the servers.
  * The name takes capital letters, digits, and underscores. The chart refuses a name that it or the server uses for something else, such as `HTTPS_PROXY`.

For `format: anthropic-messages`, replace the `gateway` block with this one:

```yaml
inference:
  gateway:
    url: "https://llm-gateway.example.com/v1/messages"
    format: anthropic-messages
    # Quote every model_map value.
    model_map:
      claude-opus-5-6: "corp-claude-opus"
      claude-sonnet-5: "corp-claude-sonnet"
```

Here, `url` is the whole URL of the gateway’s Messages route, with no `{model}`.

To keep a model’s earlier thinking with this format, first check that your gateway forwards `anthropic-beta` and `thinking.block_binding`, or turns can fail. Then, set `inference.thinking_binding` to `true`.

For `format: vertex-raw-predict`, replace the `gateway` block with this one:

```yaml
inference:
  gateway:
    url: "https://llm-gateway.example.com/v1/projects/my-project/locations/global/publishers/anthropic/models/{model}:rawPredict"
    format: vertex-raw-predict
    # Quote every model_map value.
    model_map:
      claude-opus-5-6: "claude-opus-5-6"
      claude-sonnet-5: "claude-sonnet-5"
```

Here, `url` is the gateway’s `rawPredict` route, and it must end in `/{model}:rawPredict`. A `model_map` value can’t contain a colon. The `credentials` block stays as it is. The server sends your gateway’s own credential and gets no Google credential.

[Configuration reference](https://platform.claude.com/docs/en/managed-agents/self-hosted/configuration-reference#model-gateway) lists the gateway’s other settings, such as `streaming`, and the `inference.headers` setting.

### Short-lived tokens

If your gateway takes short-lived tokens, replace the `credentials` block with this one:

```yaml
inference:
  credentials:
    supplier: oauth_exchange
    assertion:
      url: "https://app.example.com/assertion"
      auth: { type: mtls, cert_file: /etc/callback/client.pem, key_file: /etc/callback/client.key }
    exchange:
      token_url: "https://login.example.com/oauth2/token"
      grant_type: "urn:ietf:params:oauth:grant-type:jwt-bearer"
```

The server then gets each token in two steps. First, it calls an HTTP callback that you build. The callback returns an assertion, a signed statement that’s usually a JSON Web Token (JWT). Then the server exchanges the assertion at your OAuth token endpoint for the access token that it sends to the gateway.

* `auth` is how the server authenticates to the callback. The sample uses a client certificate. To use a bearer token that the server reads from a file, set `auth: { type: bearer_file, token_file: /etc/callback/token }`.
* `exchange` names your OAuth token endpoint. By default, the server sends that endpoint only `grant_type` and the assertion. If the endpoint requires more, add `client_id`, `scope`, `params`, or `auth` to `exchange`. For their values, see [Short-lived gateway tokens](https://platform.claude.com/docs/en/managed-agents/self-hosted/configuration-reference#short-lived-gateway-tokens).
* If those fields aren’t enough, leave out `exchange`. Have your callback get the access token itself and return it in the `assertion` field, which the server then sends to the gateway.
* On Kubernetes, put the certificate files and any client secret in a Secret and name it in the chart’s `server.extensionFiles.secretName`. Point `cert_file`, `key_file`, and `secret_file` at their paths under `/run/cma-server/extension-files/`.

The server sends the callback a `POST` request with this body:

```json
{
  "version": 1,
  "purpose": "inference",
  "session": {
    "id": "sesn_011CZkZAtmR3yMPDzynEDxu7",
    "agent_id": "agent_011CYm1BLqPXpQRk5khsSXrs",
    "environment_id": "env_01595EKxaaTTGwwY3kyXdtbs"
  },
  "principal": {
    "issuer": "https://login.example.com/oauth2/default",
    "subject": "00u1a2b3c4d5e6f7g8h9"
  },
  "request_id": "req_011CSHoEeqs5C35K2UUqR7Fy"
}
```

`principal` is the caller that created the session. For a [single sign-on](https://platform.claude.com/docs/en/managed-agents/self-hosted/configure#single-sign-on) caller, `issuer` is that caller’s `issuer_url`, and `subject` is the caller’s subject. For the server API key, `principal` is `{"issuer": "cma", "subject": "server"}`. Have the callback ignore fields that it doesn’t know.

The callback answers with status `200` and this body:

```json
{ "assertion": "<signed JWT>", "reuse": "session" }
```

`reuse` says which sessions can use the token. With `session`, the default, only the session in the request can, which suits a token that names one user. With `deployment`, sessions share the token, so return `deployment` only for a token that names your organization and no person.

If the callback or the token endpoint fails, the turn ends with a `session.error` event of type `model_request_failed_error`, and the session stays usable. The reason is in the server log, on a line that contains `credential supplier failed`.

If the token endpoint’s reply has no `expires_in` and the token has no `exp` claim, the server sends the token but doesn’t store it. It then asks for another token on every model call.

For the other settings, such as `renew_before` and `ca_file`, see the Configuration reference’s tables of [model gateway settings](https://platform.claude.com/docs/en/managed-agents/self-hosted/configuration-reference#model-gateway) and [short-lived token settings](https://platform.claude.com/docs/en/managed-agents/self-hosted/configuration-reference#short-lived-gateway-tokens).

### Microsoft Entra ID tokens

If your gateway checks Microsoft Entra ID tokens against its own app registration, replace the `credentials` block with this one:

```yaml
inference:
  credentials:
    supplier: azure
    azure: { scope: "api://11111111-2222-3333-4444-555555555555/.default" }
```

`scope` is the application ID URI or the application ID of the gateway’s app registration, followed by `/.default`. Name only the gateway’s own registration. A token for another resource would let whoever runs the gateway act as the server there.

The token is issued to the server’s own Azure identity, set up as for Microsoft Entra ID under [Microsoft Foundry](https://platform.claude.com/docs/en/managed-agents/self-hosted/inference-provider#microsoft-foundry). If the registration requires an app role, assign that role to the identity before you start the server. A later assignment takes effect only when the server gets another token.

The token names that identity and no person, so a gateway that must know which person is calling needs `oauth_exchange`. Run a turn through your gateway, under the identity that your servers will use, before you rely on this supplier.

## Check the provider

After you change the settings and [restart your servers](https://platform.claude.com/docs/en/managed-agents/self-hosted/configuration-reference#apply-a-change-to-the-settings-file), look for this line in the server log. It says that the server found a credential for the provider:

```text wrap
level=INFO msg="upstream credential resolved" provider=bedrock
```

The line doesn’t prove that your account has a model enabled. A missing model shows up as a `session.error` on the first turn that uses it.

A gateway that you name in `ANTHROPIC_BASE_URL` might reject the [server-side fallback](https://platform.claude.com/docs/en/build-with-claude/refusals-and-fallback/server-side-fallback) field or header. If every turn fails for that reason, set `inference.model_fallback` to `false` in the [settings file](https://platform.claude.com/docs/en/managed-agents/self-hosted/configuration-reference#where-settings-go).

## Use a newer model

To use a model that’s newer than your server’s release, follow the row for your provider. If you change a setting, [restart your servers](https://platform.claude.com/docs/en/managed-agents/self-hosted/configuration-reference#apply-a-change-to-the-settings-file).

| `inference.provider` | What to do |
| ----- | ----- |
| `anthropic` or `bedrock` | Usually nothing. The server finds the model in the provider’s model list. |
| `vertex` or `foundry` | Add the model to [`model_id_overrides`](https://platform.claude.com/docs/en/managed-agents/self-hosted/inference-provider#map-a-model-id-that-differs). If your account uses the Claude API ID, map that ID to itself. |
| `gateway` | Add the model to [`model_map`](https://platform.claude.com/docs/en/managed-agents/self-hosted/inference-provider#model-gateway), as you do for every model. |

With `anthropic` or `bedrock`, saving an agent fails with `model is not supported` if the server hasn’t found the model. Check for these causes:

* **The server can’t read the model list:** With `bedrock`, check the [list permissions and `inference.list_models`](https://platform.claude.com/docs/en/managed-agents/self-hosted/inference-provider#amazon-bedrock). With `anthropic`, a gateway in `ANTHROPIC_BASE_URL` might not serve the list. To use the model without the list, add a [model entry](https://platform.claude.com/docs/en/managed-agents/self-hosted/configuration-reference#model-entries).
* **Amazon Bedrock lists the model under another ID:** For example, the model has no [inference profile](https://platform.claude.com/docs/en/build-with-claude/claude-on-amazon-bedrock-legacy#api-model-ids) whose ID starts with your `model_id_prefix`. [Map the model ID](https://platform.claude.com/docs/en/managed-agents/self-hosted/inference-provider#map-a-model-id-that-differs).

With any provider, `system.message` events are off by default for a newer model. Before you turn them on, see `system_message_supported` in [Model entries](https://platform.claude.com/docs/en/managed-agents/self-hosted/configuration-reference#model-entries).

If you add a model entry, set its `effort_default`. Otherwise, the model can inherit an earlier model’s default effort level.