---
title: Single sign-on
url: https://platform.claude.com/docs/en/managed-agents/self-hosted/configure
description: Let people and services call your self-hosted Claude Managed Agents server with tokens from your identity provider.
---

<Note>
  To request access to self-hosted Claude Managed Agents, contact your Anthropic account team. If you belong to a Claude Console organization that already has access, [sign in to the Claude Console](https://platform.claude.com) and switch to that organization. Then reload this page.
</Note>

By default, your server accepts one shared key, the [server API key](https://platform.claude.com/docs/en/managed-agents/self-hosted#the-three-credentials). With single sign-on, each person or service can also call the server with a token from your OpenID Connect (OIDC) identity provider. The server gives the caller a role from the groups in the token. The server API key keeps working as an administrator credential.

This page shows how to add your identity provider, what each role can do, and how to let developers log in from a terminal.

## Add your identity provider

<Steps>
  <Step title="Register the server in your identity provider">
    Register the server as an API with an identifier such as `api://cma-server`, and have clients request tokens for it.
  </Step>

  <Step title="List the identity provider in the settings file">
    <Warning>
      Some providers, such as Google and GitHub Actions, sign tokens for all their customers under one issuer URL. With them, outsiders can get a token for your audience, so the `roles` entries in this step’s sample aren’t safe. If your provider works this way, follow [Providers that other organizations share](https://platform.claude.com/docs/en/managed-agents/self-hosted/configure#shared-issuer) when you write the entry.
    </Warning>

    Add an entry under `auth.issuers` in the [settings file](https://platform.claude.com/docs/en/managed-agents/self-hosted/configuration-reference#where-settings-go):

    ```yaml
    auth:
      issuers:
        - name: okta
          issuer_url: https://login.example.com/oauth2/default
          audiences: [api://cma-server]
          roles:
            - group: cma-admins
              role: admin
            - group: "eng-*"
              role: developer
    ```

    * `name` labels the issuer in log lines, and the server records it as part of the creator of each resource. Don’t change it once people have created resources.
    * `issuer_url` must equal the `iss` claim of your tokens.
    * `audiences` lists the values that a token’s `aud` claim can carry, such as the identifier from the first step.
    * `roles` maps a group to `admin`, `developer`, or `user`. The highest matching role wins.

    For the other fields, see [Issuer entries](https://platform.claude.com/docs/en/managed-agents/self-hosted/configuration-reference#issuer-entries). If your provider is Microsoft Entra ID, also see [Microsoft Entra ID](https://platform.claude.com/docs/en/managed-agents/self-hosted/configure#microsoft-entra-id).
  </Step>

  <Step title="Restart your servers and check sign-in">
    [Restart your servers](https://platform.claude.com/docs/en/managed-agents/self-hosted/configuration-reference#apply-a-change-to-the-settings-file). A caller sends the token as `Authorization: Bearer <token>` on any route that accepts the server API key.

    For every request that a token authenticated, the server logs `auth=oidc`, the issuer’s `name`, and the caller’s subject (`sub=`).
  </Step>
</Steps>

### If sign-in fails

| Response | Cause | The server’s log line contains |
| ----- | ----- | ----- |
| `401` | The token failed a check. The log line has the reason. | `oidc token` |
| `403` | The token’s groups match no `roles` entry. | `token holds no role` |

### Microsoft Entra ID

Entra ID differs from other providers in two ways. Both settings go in the issuer entry:

* **The person:** Entra ID gives a person a different `sub` in each client application, so the default would record one person as several creators. Set `subject_claim: oid`.
* **The groups:** Entra ID leaves the `groups` claim out of a token if the person belongs to many groups. That person then matches no `roles` entry. To prevent this, have Entra ID emit only the groups assigned to the application. Or assign app roles to people in Entra ID, and set `groups_claim: roles` so that the server reads app roles in place of groups.

### Providers that other organizations share

If your provider has one `issuer_url` for all its customers, only your `roles` entries keep outsiders out. Follow these rules in the issuer entry:

* Set `groups_claim` to a claim whose values only your own callers hold, such as `repository_owner_id` for GitHub Actions. For Google, use `sub`, because Google’s tokens have no groups. Don’t match on `email`, because a personal account can have a company address.
* List each of those values in quotes as a `group`, with no `*` or `?`. Delete every other `roles` entry.
* Don’t set `default_role`.

If your own authorization service replaces the built-in roles, the server doesn’t read `roles`, so that service must refuse outsiders.

## What each role can do

| Role | Agents, skills, sessions, vaults, and memory stores | Environments |
| ----- | ----- | ----- |
| `admin`, and the server API key | Sees and changes everything | Creates, changes, and deletes them, and creates their keys |
| `developer` or `user` | Sees and changes only what that caller created | Lists them, reads them, and runs sessions in them |

`developer` and `user` have the same access to these resources. A caller with either role:

* **Can’t see a resource that someone else created.** The resource is absent from lists, and a request for its ID gets the same answer as a request for an unknown ID. That includes everything created with the server API key before you turned on single sign-on.
* **Can’t share a resource** with another caller or a group.

The two roles differ if your server forwards session metadata to other services in request headers or agent tokens. A `developer` can set the forwarded keys to any value, but a `user` who sets one gets a `403` error. Those services might rely on the values, so give `developer` only to people you trust to choose them. Give everyone else `user`.

Map `admin` to exact group names. An administrator can also start a session that uses any user’s vault. So give the role only to groups that you trust with every user’s MCP tokens.

## Let developers log in from a terminal

Developers can log in through your identity provider and then use the `ant` CLI under their own identity. You do the first two steps, and each developer does the last two.

<Steps>
  <Step title="Register an application in your identity provider">
    Register a native (“public”) application that has:

    * No client secret
    * The authorization code grant with PKCE
    * The redirect URI `http://127.0.0.1/callback`

    Some providers need one of the [other redirect URIs](https://platform.claude.com/docs/en/managed-agents/self-hosted/configure#other-redirect-uris).
  </Step>

  <Step title="Add the application to the issuer entry">
    Add `login_client_id` and `login_scopes` to the issuer entry:

    ```yaml
    login_client_id: 0oa1b2c3d4e5f6g7h8i9
    login_scopes: [openid, cma-server.access]
    ```

    `login_scopes` lists the scopes that your provider needs to issue a token whose `aud` claim is in the issuer entry’s `audiences` list.

    Then, [restart your servers](https://platform.claude.com/docs/en/managed-agents/self-hosted/configuration-reference#apply-a-change-to-the-settings-file).
  </Step>

  <Step title="Log in">
    Each developer runs the login from the top of the extracted archive:

    ```bash
    ./cma-server-admin login https://cma.example.com
    ```

    The server’s URL must be `https://`, or `http://` to `localhost`, `127.0.0.1`, or `::1`. With one of the [other redirect URIs](https://platform.claude.com/docs/en/managed-agents/self-hosted/configure#other-redirect-uris), add its flag to the command.

    The command opens the provider’s sign-in page in a browser and then writes an `ant` CLI profile named `cma-server`.
  </Step>

  <Step title="Point the ant CLI at the server">
    Each developer keeps one terminal for this server and sets `ANTHROPIC_BASE_URL` there to the URL that `login` used. A new terminal needs the same command:

    ```bash
    export ANTHROPIC_BASE_URL=https://cma.example.com
    ```

    Without the variable, `ant` can send a request to `api.anthropic.com` instead of your server, even with the profile passed or activated. Any key, secret, or other data in the request goes there too. For example, `ant beta:worker` commands ignore `--profile`, and other commands stop using the active profile after `ant auth logout`.

    Don’t run Claude Code or `docker compose` in that terminal, because they read the same variable.

    With the variable set, `ant beta:worker` commands reach your server. To use the profile with other `ant` commands, pass `--profile cma-server`. If you also use Claude Code, make sure that a different profile is the default. Otherwise, Claude Code can send your token to the Claude API.
  </Step>
</Steps>

If a developer’s worker sent its environment key to `api.anthropic.com`, [replace the key](https://platform.claude.com/docs/en/managed-agents/self-hosted/kubernetes#replace-an-environment-key-for-your-own-workers).

When the token expires, the developer runs `login` again. To have the `ant` CLI renew the token instead, add `offline_access` to `login_scopes`.

### Other redirect URIs

| Provider | Redirect URI to register | Flag that developers add to the `login` command |
| ----- | ----- | ----- |
| Microsoft Entra ID | `http://localhost/callback` | `-listen localhost:0` |
| One that requires the port in the redirect URI | A URI with a fixed port, such as `http://127.0.0.1:8123/callback` | `-listen 127.0.0.1:8123` |

To list the other flags, add `-h` to the `login` command.

## Let people sign in to the console on your server

The console on your server signs people in through the application that you registered for the [terminal login](https://platform.claude.com/docs/en/managed-agents/self-hosted/configure#let-developers-log-in-from-a-terminal). To finish its setup, see [Set up sign-in](https://platform.claude.com/docs/en/managed-agents/self-hosted/console#set-up-sign-in).
